# Manage Claude for Microsoft 365 from the Enterprise Admin Console
Source: https://claude.com/docs/office-agents/admin-console

Turn on sign-in for Claude for Excel, PowerPoint, Word, and Outlook from the Enterprise Admin Console, and manage the add-in's settings there.

If you manage Claude Desktop from the
[Enterprise Admin Console](/docs/third-party/claude-desktop/admin-console), you
can manage Claude for Microsoft 365 there too.

## How console settings reach the add-in

A member signs in from the add-in with their Claude account. The add-in
then gets its connection and its settings from the console. Prompts still
go to your gateway or cloud provider.

Your settings apply only to members who sign in to this organization.
Members can change the connection. Control access at your gateway or
provider.

For what the add-in sends to Anthropic, see
[What leaves the device](/docs/office-agents/data-storage#what-leaves-the-device).
For the features that members get, see the third-party platform column in
[Differences from signing in with a Claude account](/docs/office-agents/third-party-platforms#differences-from-signing-in-with-a-claude-account).

## Before you start

Ensure that:

* You're an Owner or Primary Owner of the organization.
* Your users are members of the organization.
* The Connection page under Desktop 3P is saved. Bedrock Mantle and
  custom Bedrock base URLs aren't supported.
* Your provider meets the add-in's
  [requirements](/docs/office-agents/third-party-platforms#requirements-by-connection-path).
* If you use a gateway, it accepts members' tokens as
  `Authorization: Bearer` and
  [allows CORS](/docs/office-agents/third-party-platforms#cors-requirements)
  from `https://pivot.claude.ai`, including the `authorization` header.
* Your network allows the
  [third-party platform domains](/docs/office-agents/third-party-platforms#third-party-platforms-3p),
  plus `claude.ai`, `assets-proxy.anthropic.com`, `api.anthropic.com`,
  `hcaptcha.com`, `*.hcaptcha.com`, and `challenges.cloudflare.com`. If you
  use single sign-on, it also allows `api.workos.com` and `sso.claude.com`.
* If you use
  [IP allowlisting](https://support.claude.com/en/articles/13200993-restrict-access-to-claude-with-ip-allowlisting)
  for Claude, the allowlist includes the public IP addresses that members
  connect from.
* If you use
  [tenant restrictions](https://support.claude.com/en/articles/13198485-enforce-network-level-access-control-with-tenant-restrictions),
  the allowed list includes this organization's ID. The ID is the "Value"
  under "Desktop sign-in" on the Connection page.

If your add-in gets gateway or Foundry credentials from Microsoft Entra ID
or a bootstrap endpoint, members who sign in to this organization stop using
that setup.
[Set up Microsoft sign-in](#set-up-microsoft-sign-in-for-foundry-or-a-gateway)
first if you can. If you can't, or members use Excel, PowerPoint, or Word on
the web, keep that setup and leave sign-in off. With sign-in on, those members
may need a token or key that doesn't renew.

## Turn on sign-in

Sign-in from the add-in is off by default.

> [!WARNING]
>
> A member who selects "Log in" can also sign in with another paid Claude
> account or organization. This is true whether sign-in is on or off. With a
> personal plan, for example, the add-in sends prompts and document content
> to Anthropic, and your console settings don't apply.
>
> To block personal plans and organizations that you don't allow, set up
> [tenant restrictions](https://support.claude.com/en/articles/13198485-enforce-network-level-access-control-with-tenant-restrictions)
> and include [this organization's ID](#before-you-start) in the allowed list. Tenant
> restrictions need a proxy with TLS inspection, and they cover only traffic
> through that proxy. A member can still authorize the sign-in from a device
> or network that doesn't use the proxy, such as a phone or a home network.

**1. Open the Office Agents page**

On claude.ai, switch to the organization and open Organization
settings, Products, Office Agents.

**2. Turn on the switch**

Turn on "Allow sign-in from the Claude add-in". If your provider is
Bedrock, also enter "IAM role for the Microsoft 365 add-in". Select
"Save changes".

**3. Deploy the add-in**

Deploy the add-in from Microsoft AppSource for
[Excel, PowerPoint, and Word](/docs/office-agents/excel#deploy-to-your-organization)
or [Outlook](/docs/office-agents/outlook#deploy-to-your-organization).
Outlook also needs Microsoft Graph admin consent.

If you can't deploy from AppSource, use the manifest file for
[Excel](/docs/office-agents/excel#deploy-to-your-organization),
[PowerPoint](/docs/office-agents/powerpoint#deploy-with-a-custom-manifest),
[Word](/docs/office-agents/word#deploy-with-a-custom-manifest), or
[Outlook](/docs/office-agents/outlook#install-from-a-manifest-file).
Either way, replace any manifest made for a third-party platform,
because it can hide "Log in".

**4. Give members a credential**

Give members the credential for your provider:

* **Gateway**: a gateway token
* **Foundry**: a Foundry API key
* **Vertex AI**: a Google client ID and secret
* **Bedrock**: no credential

Members need no token or key where
[Microsoft sign-in](#set-up-microsoft-sign-in-for-foundry-or-a-gateway)
is set up and available.
The add-in can't use Claude Desktop's other sign-ins or its helper script.

## Set up Microsoft sign-in for Foundry or a gateway

If your Connection page uses Microsoft Entra ID to sign in to Foundry or your
gateway, the add-in can connect with the work account that's signed in to
Office. It uses the Entra app on that page and renews the token itself. For
Foundry, the page must name the resource, tenant ID, and client ID.

This works only in Microsoft's commercial cloud. A gateway's issuer must be
`https://login.microsoftonline.com/<tenant ID>/v2.0`. A gateway that takes
an access token needs a scope for its own API. The scope must name the API by
a URI, such as `api://example.com/.default`, or by the client ID of the Entra
app on the Connection page, such as `<client ID>/.default`.

Use an access token for your gateway if you can. An ID token lasts about an
hour, and Office can keep returning it after it expires. The add-in waits up to
30 minutes for a new one. A member who opens the add-in or sends a message in
that time sees the connection form, and may not be able to connect until Office
issues a new token. The message isn't sent. If they keep the add-in open, its
text is usually back in the message box after they connect.

Microsoft sign-in is available only where Office itself signs in for the
add-in. Don't rely on it in Excel, PowerPoint, or Word on the web, or in
versions of Office that don't support nested app authentication. Where it isn't
available, members enter a gateway token or Foundry key in the form, and it
doesn't renew. If your gateway or Foundry resource takes only Microsoft Entra
tokens, those members have no lasting way to connect.

> [!WARNING]
>
> Another Claude organization that a member authorizes can request the member's
> tokens from any of your Entra apps that has the redirect URI below, and send
> them to its own address. That covers ID tokens, and access tokens for
> Azure AI or other APIs that the app has consent for. The tenant restrictions
> in [Turn on sign-in](#turn-on-sign-in) limit this only for traffic through your
> proxy.

**1. Restrict sideloading**

A sideloaded manifest can request tokens from an app that has the redirect
URI in the next step. These settings limit sideloading, but may not block
every way to do it:

* **Excel, PowerPoint, and Word**: after you deploy the add-in,
  [turn off Office Store access](https://learn.microsoft.com/en-us/microsoft-365/admin/manage/manage-addins-in-the-admin-center),
  then check that members still see the add-in.
* **Outlook**: remove the
  [My Custom Apps role](https://learn.microsoft.com/en-us/exchange/clients-and-mobile-in-exchange-online/add-ins-for-outlook/specify-who-can-install-and-manage-add-ins).

**2. Add the redirect URI**

In the Entra app registration, add a Single-page application platform with
the redirect URI `brk-multihub://pivot.claude.ai`.

If the app also has `https://pivot.claude.ai/msal-redirect.html`, remove
it unless a manifest's or Bedrock's sign-in uses this app in Office on the
web. This sign-in doesn't need it.

**3. Grant consent and access**

Grant admin consent for the app's permissions. A gateway that takes an ID
token needs the Microsoft Graph delegated permissions `openid`, `profile`,
`email`, and `User.Read`. For Foundry, the app needs the Azure Cognitive
Services delegated permission `user_impersonation`, and members need the
Cognitive Services User role on the resource.

If Microsoft sign-in is available but the add-in can't sign in or renew the
token by itself, it shows "Use your Microsoft account" above the connection
form.

## Sign in as a member

Send members these steps. Replace `<organization name>` with the
organization's name as shown on claude.ai. In step 4, keep only the line for
your provider.

A member whose add-in is already connected logs out first. Logging out
[deletes their saved Outlook conversations and writing style](/docs/office-agents/data-storage#outlook-data-deleted-when-a-sign-in-ends).

You can start from this text:

```text wrap theme={null}
Please sign in to <organization name> from the Claude add-in in Excel, PowerPoint, Word, or Outlook.

1. Open the add-in. If it's already connected, select "Logout" from the "More options" menu, then "Sign out" if asked. Logging out permanently deletes your saved Outlook conversations, writing style, and what Claude has learned about your writing.
2. Select "Log in". The add-in shows a code, and a browser page opens. If no page opens, select "Continue in browser".
   - If the page asks you to sign in to Claude, use your work email.
   - If the page shows the add-in's code, select "Connect". If the code differs, close the page and tell your admin.
   - If the page asks for a code, enter the one from the add-in and select "Connect".
   - If the page then asks for an organization, pick <organization name>. It shows "Enterprise 3P" under its name.
3. Check that the page shows "Authorizing for" with <organization name>. Only then select "Authorize".
   - If it shows something else, select "Switch organization", pick <organization name>, and select "Authorize".
   - If you can't switch to it, select "Decline" and log out of claude.ai in that browser. Then repeat step 2 and sign in with your work Claude account.
4. Return to the add-in.
   - Gateway: enter the token from your admin and select "Continue".
   - Foundry: enter the API key from your admin and select "Continue".
   - Vertex AI: enter the client ID and secret from your admin and select "Continue". A Google sign-in page opens in your browser. Sign in with your work Google account. Then select "Copy sign-in code". Paste the code into the add-in.
   - Bedrock: enter nothing. The add-in uses your Microsoft work account.
5. If another Office app asks you to log in, repeat steps 2 to 4 in that app.

If you see an error message, send a screenshot to your admin.
```

If you set up
[Microsoft sign-in](#set-up-microsoft-sign-in-for-foundry-or-a-gateway), use
this text for step 4:

```text wrap theme={null}
4. Return to the add-in. If it doesn't connect by itself, select "Use your Microsoft account". If that button isn't shown or doesn't connect you, enter the token or key from your admin and select "Continue".
```

## Change settings or turn off sign-in

The Office Agents page controls Office apps, features, document access
policies, and skills.

The add-in also uses the console's model list, OpenTelemetry collector, and
[some MCP servers](#check-which-mcp-servers-the-add-in-uses). The
[collector](/docs/office-agents/opentelemetry#endpoint-requirements) and the
servers must allow CORS too.

* **When changes take effect**: a change usually reaches an add-in that's
  online within about 10 minutes. If it doesn't, ask the member to restart
  the Office app.
* **Skill limits**: list up to 200 skills under "Skill bundles". The add-in's
  [limits on skill downloads](/docs/office-agents/third-party-platforms#skill-limits-for-a-bootstrap-endpoint)
  apply too.
* **Skill URLs**: the console refuses a pre-signed Amazon S3 URL, because that
  URL holds an AWS access key ID. To serve a skill file from S3, use a URL
  with no key ID in it, such as an Amazon CloudFront URL.
* **Configuration size**: the console stores at most 256 KiB for your whole
  configuration, including Claude Desktop settings and permission policies.
  Long skill URLs and descriptions can reach this limit before you list 200
  skills. Whichever setting you change, a save that goes over the limit fails
  with "The configuration as a whole: Must be at most 256 KiB as JSON." To
  save, shorten skill URLs or descriptions, or remove skills.
* **After you change the connection**: ask members to select "Logout" and
  sign in again. Logging out
  [deletes their saved Outlook conversations and writing style](/docs/office-agents/data-storage#outlook-data-deleted-when-a-sign-in-ends).
  A new gateway address or header applies without logging out if their
  token still works.
* **To turn off sign-in**: turn off the switch and select "Save changes".
  Members then see "Claude
  isn't available for your organization here".

## Check which MCP servers the add-in uses

The add-in uses a server from "Managed MCP servers", on the Connectors page
under Desktop 3P, only if its settings match this table. The add-in can't
apply tool rules, so any rule removes the whole server from the add-in, even
one set to "allow".

| Setting | What the add-in needs |
| - | - |
| "Transport" | "Streamable HTTP", or "SSE (legacy)" if the server also accepts Streamable HTTP |
| "URL" and "Headers" | No placeholder in double braces, such as `{{name}}` |
| "Tool policy" | No rules |
| "Headers helper script" | Empty |
| "OAuth" | "None" or "Auto-register (dynamic client registration)" |

The add-in also doesn't use the built-in "Microsoft 365", "Web search", and
"GitHub" servers.

Members don't see a server that the add-in doesn't use, and neither the add-in
nor the console says why. If the add-in can use no server, the
["Connectors" menu](/docs/office-agents/connectors-and-skills#connectors) is missing
or says "No connectors available".

Where you set a tool rule decides who loses the server in the add-in:

* **In the server's "Tool policy"**: all members lose it. A group's
  [permission policy](/docs/third-party/claude-desktop/admin-console#per-group-permission-policies)
  can't clear the rule.
* **In a group's permission policy**: every member of that group loses it,
  even if another of their groups selects the server without a rule.

> [!WARNING]
>
> Claude Desktop uses the same tool rules. If you remove a rule to bring a
> server back to the add-in, a tool set to "blocked" can run in both Claude
> Desktop and the add-in. To keep a tool blocked, keep the rule. The server then
> stays out of the add-in.
>
> Without a rule, the member's approval is the add-in's only check on a tool.
> The add-in asks before each call, unless the member selects the "Always allow"
> button for that server, such as "Always allow FactSet tools". That choice
> covers all of the server's tools.

A server that the add-in uses connects in one of two ways:

* **"None" with at least one entry under "Headers"**: the add-in sends those
  headers and connects with no sign-in. A server that needs no sign-in still
  needs one entry, such as `X-Tenant-ID`.
* **"Auto-register (dynamic client registration)", or "None" with no
  "Headers"**: each member selects "Connect" in the "Connectors" menu and signs
  in with OAuth. The authorization server must support dynamic client
  registration.

Use OAuth sign-in for a server that needs a credential. With sign-in through
the console, the add-in has no supported way to send a fixed key or token. The
console refuses a header that looks like a credential, such as `Authorization`
or `X-API-Key`, and the headers helper script that it suggests removes the
server from the add-in.

If a server shows "Connection failed" in the "Connectors" menu, or a member
sees an error after selecting "Connect", check that the server meets the
[CORS requirements for connectors](/docs/office-agents/third-party-platforms#cors-requirements-for-connectors).
Where those requirements say `headers`, use the names under "Headers". With
OAuth sign-in, the authorization server must meet them too, and both servers
must meet the
[OAuth sign-in requirements](/docs/office-agents/third-party-platforms#oauth-sign-in-requirements).

## Withhold an MCP server

You can withhold a server from both the add-in and Claude Desktop in two ways:

* **From everyone**: remove it in the console.
* **From a group**: set a server list in that group's
  [permission policy](/docs/third-party/claude-desktop/admin-console#per-group-permission-policies)
  without it. A member keeps the server if they're also in a group whose
  policy selects it, unless
  [a tool rule](#check-which-mcp-servers-the-add-in-uses) removes it from the
  add-in.

The add-in doesn't use a server's "Default state". A server set to "Off" works
like any other, and members can switch it off in the
["Connectors" menu](/docs/office-agents/connectors-and-skills#connectors).

No console setting removes the "Always allow" button, such as "Always allow
FactSet tools", from a connector's approval card in the add-in. A tool policy
doesn't remove it either: the add-in doesn't connect to a server that has any
tool policy rule in the console, whatever the rule's value. To keep a server's
tools from members, withhold the server.

## Troubleshoot member sign-in

If a member can't finish signing in, ask them for a screenshot and find what
it shows in this table. After you fix the problem, ask the member to select
"Try again" or to sign in again.

| The member sees | What it means | What to do |
| - | - | - |
| In the browser, "Authorizing for" with another organization's name, or "Signed in as" in its place | The browser is signed in to another Claude organization or to a personal account. | Ask the member to follow step 3 under [Sign in as a member](#sign-in-as-a-member), or to start again from step 1 if they already selected "Authorize". If they can't switch to your organization, [invite or provision](/docs/third-party/claude-desktop/admin-console#connect-your-identity-provider) their work account. |
| In the browser, "We couldn't verify your browser" | The browser check on claude.ai couldn't finish. | Allow `hcaptcha.com` and `*.hcaptcha.com` on your network. |
| In the add-in, "Claude isn't available for your organization here" | The member can't use add-in sign-in in the organization that they chose. | Check that the Connection page under Desktop 3P is saved and that "Allow sign-in from the Claude add-in" is on under Office Agents. Check that the member is still in the organization. If they chose another of your organizations, ask them to select "Sign out" and sign in again. |
| In the add-in, "Couldn't load your organization's settings" | The add-in couldn't get your settings from `api.anthropic.com`. | If "Try again" fails, check that your network allows `api.anthropic.com`. If you use an IP allowlist, check that it includes the address that the member connects from. If you use tenant restrictions, check that they list [this organization's ID](#before-you-start). |
| In the add-in, "This add-in can't use your organization's Bedrock base URL" or "This add-in can't use your organization's inference provider" | The first message means that the connection has a custom Bedrock base URL. The second means that it uses Bedrock Mantle. The add-in supports neither. | Either change the connection on the Connection page, which also changes it for Claude Desktop, or turn off "Allow sign-in from the Claude add-in" under Office Agents. If you turn it off, [deploy the add-in with its own connection](/docs/office-agents/third-party-platforms#deploy-the-add-in-for-your-organization) and ask members to select "Sign out". |
| In the add-in, "Connection failed" | The add-in has your settings but can't connect to your provider. | Ask the member to select "Copy error details" and send you the text. Find the error under [Troubleshooting for third-party platforms](/docs/office-agents/third-party-platforms#troubleshooting). For a gateway, also check [CORS](/docs/office-agents/third-party-platforms#cors-requirements). To enter another credential, the member selects "Go back". |