# Connectors and Skills
Source: https://claude.com/docs/office-agents/connectors-and-skills

Extend Claude for Excel, PowerPoint, Word, and Outlook with external context and reusable task recipes.

Connectors and Skills work the same way across Claude for Excel,
PowerPoint, Word, and Outlook. Both are enabled in your Claude settings.

> [!NOTE]
>
> This page describes Connectors and Skills when you sign in with your
> Claude account directly. When connecting through a third-party platform
> such as Amazon Bedrock, Google Cloud Vertex AI, Microsoft Foundry, or an
> LLM gateway, connectors are the MCP servers your admin configures.
> Skills from your Claude settings aren't available there, but built-in
> skills, skills your admin provides, and skills you upload are. See the
> feature comparison in
> [Use Claude for M365 with third-party platforms](/docs/office-agents/third-party-platforms)
> for the current status by connection mode.

## Connectors

Connect external tools to give Claude context beyond what's in the file
or email you have open. In any Claude for M365 add-in, click the **+** button below
the chat input and select **Connectors** to see available options.

Common connectors used with Claude for M365 include S\&P Global, LSEG, and
Daloopa for financial data, plus any custom connectors your
organization has enabled.

> [!WARNING]
>
> Custom connectors can introduce security risks. Before enabling one,
> review [Get started with custom connectors using remote MCP](https://support.claude.com/en/articles/11175166-get-started-with-custom-connectors-using-remote-mcp)
> for guidance on what to consider.

## Skills

Skills you've enabled in your Claude settings are available in all
Claude for M365 add-ins. Claude applies relevant Skills automatically
based on what you're doing.

You can also invoke a Skill directly: type `/` in the sidebar to see
Skills available for the app you're in, then select one, such as
`/deck-check` in PowerPoint. Skills that aren't relevant to the current
app are excluded from this list.

See [Use Skills in Claude](https://support.claude.com/en/articles/12512180-use-skills-in-claude)
for details on enabling and managing Skills.

## Related

See the per-app guides for setup and feature details.

* [Use Claude for Excel](/docs/office-agents/excel)
* [Use Claude for PowerPoint](/docs/office-agents/powerpoint)
* [Use Claude for Word](/docs/office-agents/word)
* [Use Claude for Outlook](/docs/office-agents/outlook)