# Data storage and retention
Source: https://claude.com/docs/office-agents/data-storage

Where Claude for M365 stores chat history, skills, and credentials on each user's device, why reinstalling or switching add-ins keeps that data, how long it is kept, and why the add-in asks users to sign in again.

Claude for M365 stores chat history, uploaded skills, connector registrations,
and sign-in credentials on each user's own device, in the browser storage of
the webview that Office provides. Anthropic does not back up this data, and
nothing syncs between devices or browsers, except a skill that a user saves to
their Claude account. Some of it still leaves the device while the add-in is in
use, as [What leaves the device](#what-leaves-the-device) describes.

A device that is rebuilt, reimaged, or handed to someone else loses this data
unless you export it first.

## Every Claude for M365 add-in shares one store

Users run more than one Claude for M365 add-in over time: the per-app store
listings, an enterprise sideload, or a custom manifest that points the add-in at
your own cloud. All of them are served from `https://pivot.claude.ai`, and
browser storage is keyed to that address. They therefore read and write the same
store on a given device.

![Separate Claude for M365 add-in installs, each with its own add-in ID, all served from pivot.claude.ai and sharing one store that holds the add-in's IndexedDB databases and local storage](https://mintcdn.com/claude-ai/Me8WDdsGcDilWlCG/images/office-agents/data-storage/storage-shared.png?fit=max\&auto=format\&n=Me8WDdsGcDilWlCG\&q=85\&s=afd83bb143c53d579782a7b3a81b06ce)

The reason is the ordinary web rule. Office reads the manifest, finds the
`<SourceLocation>` URL, and opens it in an embedded browser. From that point the
browser behaves as any browser does: it hands storage to the page's address,
meaning its scheme, host, and port. The add-in's ID, version, and display name
never enter the lookup, so a manifest is closer to a bookmark than to a
container. Deleting a bookmark does not delete the site's cookies.

Two consequences follow:

* A query string is not part of an address. A third-party manifest is built for
  one organization and carries that organization's configuration in a query
  string, so no two are alike. All of them still land in the same store as every
  other install.
* Changing the address does create a new, empty store. Serving the add-in from a
  different host, a different port, or over `http` instead of `https` gives it
  somewhere else to read and write. The previous store still exists, but nothing
  reads it.

The table below gives the result for each change users and administrators
actually make.

| Change | Result |
| - | - |
| Uninstall and reinstall the same add-in | Data intact |
| Move to a different store listing, or to one published with a new ID | Data intact. A new listing means a new add-in ID, not new storage |
| Move from a sideloaded manifest to a store listing, or the reverse | Data intact |
| Swap the standard manifest for the custom third-party manifest, or the reverse | Storage intact, but the history list changes, because the connection mode change is an identity change. See [what chat history is keyed to](#what-chat-history-is-keyed-to) |
| Run a store install and a sideloaded manifest at the same time | Shared storage. Two entries in Office, one history. Remove one to avoid confusion |
| Bump the manifest version, or issue a new ID to clear an Admin Center cache | Data intact |
| Serve the add-in from a different host or port, or over `http` | A new empty store |
| Rebuild, reimage, or wipe the profile on the device | Data destroyed. Export first |

## What Claude for M365 stores

The table below lists the add-in's IndexedDB databases and its local storage,
all inside the signed-in user's operating system profile, with what each one
holds and what it is scoped to.

| Store | Contents | Scoped to |
| - | - | - |
| `claude-chat-history` | Conversation transcripts with their titles and timestamps, and some files in full. A transcript includes the document, email, and calendar content that Claude read. The add-in keeps images, PDFs, `.pptx` files, and `.potx` files that a user attaches, and every file that a user attaches to the chat in Outlook, in a third-party platform deployment, or while code execution is off. It also keeps any other file that Claude downloads to the device to work with, the files of skills a conversation used, and files returned by connectors, as well as data that Claude saves while it works. These files and data can include document content and, in Outlook, email and calendar data from Microsoft Graph. Each saved conversation also keeps the name, type, and size of every attached file and, in Excel, Word, and PowerPoint, the document's file path or URL | One user, one organization, one Office app. See [What chat history is keyed to](#what-chat-history-is-keyed-to) |
| `claude-chat-history-second` | The same as `claude-chat-history`. The add-in uses it on a device where the browser couldn't create that database. Both can then hold conversations | The same as `claude-chat-history` |
| `claude-local-skills` | Skills the user uploaded, including any templates bundled with them, and skills Claude drafted that the user saved locally | The device profile, not the individual user |
| `claude-mcp-gateways` | Client registrations, and access and refresh tokens, for connectors the user has authorized. An entry made while signed in to an organization that [manages the add-in from the Enterprise Admin Console](/docs/office-agents/admin-console) also holds the IDs of that organization and of the user's account | The connector's address, not the individual user. An entry that holds organization and account IDs is also scoped to that organization and account |
| `claude-mail-style` | Claude for Outlook only: learned writing style, draft preferences, and scratchpad | One user |
| `claude-memory` | Only with a Claude account sign-in, and only when memory is on: notes that Claude saves so it can use them in later conversations, such as the user's role, their feedback on Claude's work, and details of their projects. A note can include content from a document Claude read. Each note holds its file name, its text, the user's ID, and the time it was last changed | One user |
| `claude-office-inflight` | Crash-detection records. There is one record for each add-in pane that is running a tool call. It holds a random ID for the pane, the conversation's ID, the Office app and its version, the start time, the tool's name, the identifier of the add-in build that started the call, whether an extra protection for the scripts Claude runs was turned on for the pane, and, in Excel, Word, and PowerPoint, the document's file path or URL if it had one when the add-in opened. In place of the name of a connector's tool, or of a tool that the add-in does not have, it holds a fixed label, and it notes that the name was checked. [What the add-in reports when a tool call never finishes](#what-the-add-in-reports-when-a-tool-call-never-finishes) gives what the add-in sends from a record that it finds later. [Data retention](#data-retention) gives when each record is deleted | The device profile, not the individual user |
| `claude-office-snipped-results` | No conversation content from current versions of the add-in, which keep the parts of a conversation that were moved out of Claude's working context in memory and, for a saved conversation, with that conversation. Current versions store only the time of the last sign-out or account switch here. Earlier versions also kept those parts here. Those parts can include document content. [Data retention](#data-retention) gives when what earlier versions left is deleted | The device profile, not the individual user |
| Local storage | Settings, onboarding and terms flags, the active sign-in profile, a per-installation identifier and a one-way hash of the user's Entra ID object ID, either of which [chat history can be keyed to](#what-chat-history-is-keyed-to), and file identifiers for two markers: a file where the user started a new chat, kept until a message is sent or a saved conversation is opened there, and a file whose last conversation the pane is reopening, kept until it shows. In Word, while the add-in has Track Changes turned on to apply a batch of suggestions, also a copy of the identifier that it writes into the document as `claude.trackingSwitchedOn`, with the start time and the document's file path or URL if it has one. A copy that outlasts the batch stays, with no time limit, until the pane opens in a document that holds the same identifier or a later such batch replaces it. Where sensitivity label checks are on for your organization, also the IDs of the Microsoft Entra tenants linked to it, the IDs of the labels it blocks, and when the add-in last checked them. Versions of the add-in from early December 2026 also saved, in the settings, the ID of the Claude account and a one-way hash of the Entra ID object ID last seen on the device. Current versions do not use or update either, and both stay with the settings, after sign-out too | The browser profile |

Conversations, memory notes, and the Outlook writing style guide are scoped to
the individual user. Uploaded skills, connector registrations, crash-detection
records, and conversation parts that earlier versions of the add-in moved out
of Claude's working context are scoped to the storage location instead, so
anyone who reaches the same store shares them. The exception is a connector
registration that holds organization and account IDs: the add-in uses it only
while that account is signed in to that organization. The Windows and macOS sections below describe what splits a store
on each platform.

This only applies where people share a single operating system account. That
arrangement already shares the browser profile, saved sessions, and local files
between them, so the guidance is the same as for any browser-based tool: give
each person their own operating system account.

Apart from the edits a user asks Claude to make, Claude for M365 writes up to
two values into the Office document itself, as add-in settings, when it is used
in Excel, PowerPoint, or Word. The first, `claude.fileId`, written when the
task pane opens, is a random identifier that lets the add-in recognize the file
after a rename or a Save As, and reopen the user's most recent conversation in
that file when the pane next opens in it. A copy made with Save As keeps the
same identifier, so in a copy, or in the same file under another name or folder,
the pane offers the earlier conversation rather than reopening it. The second,
`Office.AutoShowTaskpaneWithDocument`, asks Office to open the Claude task pane
when the document opens. [Microsoft supports automatic opening](https://learn.microsoft.com/office/dev/add-ins/develop/automatically-open-a-task-pane-with-a-document)
only for add-ins that are centrally deployed or sideloaded, and only for people
who already have that add-in.

Claude for Word can write a third value, `claude.trackingSwitchedOn`. When the
add-in applies a batch of suggestions as tracked changes in a document that has
Track Changes off, it stores a random identifier under this name and turns
Track Changes on for those writes. It removes the value once Track Changes is
back off.

If the pane closes first, or Word does not turn Track Changes off, the value
stays until the pane next opens in that document with write access. The add-in
then removes it. It also turns Track Changes off, but only if all of these
hold:

* The pane runs in the same browser profile.
* The document is at the same path or URL.
* The batch started less than 10 minutes earlier.

None of these values holds user information or conversation content. Office
stores them in the file together with a reference to the add-in, so they travel
with the document if it is shared, and the file shows that the add-in was used
with it.

Once the user has signed in or connected and the chat has opened, the **In
this file** switch, under **Auto-open Claude** in the add-in's settings, shows
the value of `Office.AutoShowTaskpaneWithDocument` in the open file. Turning the
switch off stores `false` in the file, which is Microsoft's documented way to
turn automatic opening off, and it stays off until someone turns the switch on
again, which stores `true`. Any change to this setting takes effect once the
file is saved. The setting applies to anyone who opens the file with an add-in
that has the same add-in ID; add-ins with different IDs each keep their own
value. The add-in writes the value and shows the switch in every install,
including those where Office does not support automatic opening. In a file that
is open read-only, the add-in does not show **In this file** and leaves this
setting unchanged.

In a file where `Office.AutoShowTaskpaneWithDocument` has no value yet, the
user's **In files where you've opened Claude** switch, under **Auto-open
Claude** in the add-in's settings, decides what the add-in does when the chat
first opens in that file. While that switch is on, the add-in stores `true` and
**In this file** starts on. While it is off, the add-in leaves this value unset
and **In this file** starts off; the add-in still writes `claude.fileId`. A file
that already holds a value keeps it whatever this switch says.

The add-in saves the **In files where you've opened Claude** setting in local
storage with its other settings, so it applies only in the storage the add-in is
using. It does not follow the user to another device or browser, and it can
differ between Office apps on one device: on macOS each Office app has its own
storage, and on Windows two Office apps can have separate storage, as
[Sign-in and credentials](#sign-in-and-credentials) describes.

That setting is on until the user changes it. It starts off instead in two cases:
when an administrator has turned the default off with the
`auto_open.default_on` feature control described under
[Admin feature controls](/docs/office-agents/third-party-platforms#admin-feature-controls),
and when the add-in cannot confirm the administrator's settings for the
connection in use, such as a connection the user chose to keep when the
deployment named another. In both cases the user can still turn it on. A choice
the user has made stays in force if an administrator changes the default later.

Session logging is a setting in Claude for Excel that writes conversation
summaries into the workbook. It is off by default. A user turns it on in the
add-in's settings or by asking Claude. The setting is saved in local storage,
not in the workbook, so it applies to every workbook opened with that browser
profile. While it is on, Claude keeps a sheet named `Claude Log` as the first
tab of the workbook and adds a row for each exchange, with the date, a summary
of what the user asked, what Claude did, and the result.

The `Claude Log` sheet is ordinary workbook content. It travels with the file
when the file is shared, and it stays in the workbook after session logging is
turned off, until someone deletes it.

### What the add-in reports when a tool call never finishes

The add-in normally deletes a tool call's record in `claude-office-inflight`
when the call ends. When a Claude for M365 add-in that uses the same store next
opens and finds a record from a call that began more than 10 minutes earlier,
Office or the add-in usually closed during the call. The add-in sends a usage
event for that record, counts it in a metric, and deletes it.

The table below shows what each report adds to the fields that every usage event
or metric carries, which [What leaves the device](#what-leaves-the-device)
describes. Those common fields describe the pane that sends the report, which
can be in a different Office app from the pane that ran the call. Neither report
carries the document's path.

| Added field | Usage event | Metric |
| - | - | - |
| The Office app that ran the call | Yes | Yes |
| That app's version | Yes | No |
| The tool's name or its fixed label | Yes | Yes |
| The pane's and the conversation's IDs | Yes | No |
| The time from the call's start until the record was found | Exact time and one of six ranges | Range |
| Whether an extra protection for the scripts Claude runs was turned on for the pane | Yes | Yes |
| Whether the build that found the record is the build that started the call: yes, no, or unknown | Yes | Yes |

## Sign-in and credentials

Every store above holds only content, with two exceptions. Local storage holds
the signed-in user's identity: the credential the add-in presents to the model
endpoint you configured. `claude-mcp-gateways` holds an access token, and a
refresh token when the connector issues one, for each connector that your
deployment configures and the user has authorized.

Local storage also holds the Microsoft Entra ID tokens that Microsoft's sign-in
library keeps for the add-in, such as the token that Claude for Outlook uses to
call Microsoft Graph.

While a member is signed in to Claude for Outlook with an organization that
[manages the add-in from the Enterprise Admin Console](/docs/office-agents/admin-console),
the library keeps new tokens for its Microsoft Graph calls only in memory. It
still saves the tokens from an Amazon Bedrock sign-in in local storage,
including a Microsoft Graph access token with the `User.Read` permission. The
library does not remove tokens that it saved in local storage earlier.

What the credential is depends on how users sign in:

* A Claude account sign-in stores an access token, and a refresh token that the
  add-in uses to get a new access token.
* A Vertex AI sign-in stores a Google refresh token with the `cloud-platform`
  scope, and the OAuth client ID and client secret that you configured.
* An Amazon Bedrock sign-in stores the user's Entra ID token and sign-in name,
  and short-lived AWS credentials. A Foundry sign-in through Microsoft Entra ID
  stores a short-lived Entra ID access token for the resource that your
  manifest's Entra scope names. A
  [Microsoft sign-in managed from the Enterprise Admin Console](/docs/office-agents/admin-console#set-up-microsoft-sign-in-for-foundry-or-a-gateway)
  stores a short-lived token from Microsoft Entra ID for your gateway or Foundry
  resource, and Microsoft's sign-in library keeps that sign-in's tokens only in
  memory. The add-in renews all of these automatically.
* A gateway token or API key that you configure yourself is held until you
  change it. A gateway token from a bootstrap endpoint is fetched again each
  time the add-in loads, shortly before any expiry that the endpoint declares
  and then at growing intervals while that fetch fails, and after the gateway
  rejects a request as unauthorized.

Where Office provides storage for the add-in, the add-in also writes a second
copy of the sign-in there, and reads it back when the browser copy is missing.
An exception is a Claude account sign-in to an organization that manages the
add-in from the Enterprise Admin Console. The add-in keeps that sign-in only in
local storage, so members can be asked to log in again in another Office app.
Signing out deletes both copies of the sign-in, and the connector tokens, from
the storage that the add-in is using. Other Claude task panes that share that
storage sign out too. On macOS each Office app has its own storage, and on
Windows two Office apps can have separate storage. An Office app with its own
storage keeps its sign-in and connector tokens until the user signs out there
too. Signing out does not delete the tokens that Microsoft's sign-in library
keeps.

Signing out also asks Anthropic to revoke the Claude account sign-in that the
task pane holds, including a sign-in to an organization that
[manages the add-in from the Enterprise Admin Console](/docs/office-agents/admin-console),
so that it cannot be used to get new access tokens. The add-in
sends this request once and does not try again if it fails. A separate Claude
sign-in in an Office app with its own storage is not revoked. Signing out does
not revoke any other credential with the service that issued it. That includes
the connector tokens, the tokens that Microsoft's sign-in library keeps, Vertex
AI, Amazon Bedrock, and Foundry sign-ins, and a gateway token or API key.

The add-in does not encrypt these credentials. The boundary protecting the
browser copy is the operating system account: a standard account on the same
machine cannot read it, an administrator account can, and disk encryption,
where the device uses it, covers the device at rest. Where the deployment signs
in to a cloud provider, the credential is obtained on the device and used from
the device. A gateway token
or API key that you issue centrally is distributed to every user's device, so
treat it as you would any other shared secret.

> [!WARNING]
>
> An export of a user's add-in data contains these credentials as well as
> conversation text, because the export copies local storage. Treat an export
> folder as a secret. It also holds the connector tokens from
> `claude-mcp-gateways`, so deleting only its local storage folder does not
> remove every credential. A rebuilt machine signs in again regardless.

## When users have to sign in again

A sign-in with a claude.ai account, including one to an organization that
[manages the add-in from the Enterprise Admin Console](/docs/office-agents/admin-console),
expires 27 to 30 days after the user signed in, however often they use the
add-in. Users then sign in again. A sign-in can end sooner, for example when it
is revoked, or when the user signs out in a task pane that shares the same
storage.

If the add-in asks users to sign in with their Claude account each time they
open it or their browser, the browser or device is probably not keeping the
storage that holds the sign-in. Check for these causes:

* Blocked third-party storage: in Office on the web, where browsers treat the
  add-in's [storage as third-party](#where-the-data-sits-on-macos), a browser
  setting or policy that blocks third-party cookies or site data is likely to
  stop the add-in from saving the sign-in.
* Safari: in Office on the web, Safari is likely to drop the sign-in each time
  it quits, because it keeps an embedded site's storage only until then.
* Private browsing: in Office on the web, closing a private window is likely to
  remove the sign-in.
* Clearing on exit: a browser setting or policy that clears site data, or that
  uses temporary profiles, is likely to remove it each time the browser closes.
* Profile cleanup: on desktop, a virtual desktop that does not keep the user
  profile, or cleanup that deletes Office's add-in storage, is likely to remove
  it.

To keep the sign-in in Office on the web, use a normal window in a browser
other than Safari, with a profile that keeps site data and allows it for
embedded sites.

An Office app or Office account with
[storage of its own](#sign-in-and-credentials) needs its own sign-in.

## Where the data sits on Windows

On Windows the store is split by signed-in Office account. Local storage is one
database for the whole browser profile rather than one per address, which is the
main difference from macOS.

![Windows layout: the webview2 folder contains one folder per signed-in Office account, each holding an IndexedDB folder named after the add-in address and a Local Storage folder shared by every address](https://mintcdn.com/claude-ai/Me8WDdsGcDilWlCG/images/office-agents/data-storage/storage-windows.png?fit=max\&auto=format\&n=Me8WDdsGcDilWlCG\&q=85\&s=c26c373de5dc24f0e3860dab2946fdbc)

If chat history looks missing on Windows, check the signed-in Office account
before anything else. Signing back in to the original account restores the
history with nothing to copy or repair.

If the account is right and the history went missing after a Microsoft 365
update, see
[Chat history and skills missing after a Microsoft 365 update on Windows](#chat-history-and-skills-missing-after-a-microsoft-365-update-on-windows).

## Where the data sits on macOS

On macOS the store is split by Office app instead. Each app runs in its own
sandbox container, so Excel, Word, PowerPoint, and Outlook always keep separate
histories, and local storage sits inside the folder for a single address.

![macOS layout: each Office app has its own container holding one folder per address, each with a per-address LocalStorage SQLite file and an IndexedDB folder that holds one SQLite file per database](https://mintcdn.com/claude-ai/Me8WDdsGcDilWlCG/images/office-agents/data-storage/storage-macos.png?fit=max\&auto=format\&n=Me8WDdsGcDilWlCG\&q=85\&s=64e3ebedf8811892216ceb827d716ba3)

Office on the web behaves differently again. The add-in runs in a cross-origin
frame, so browsers treat its storage as third-party. Tracking prevention,
policies that block third-party cookies, and similar controls partition or evict
it. Browsers evict third-party storage on their own schedule, so treat chat
history on Office on the web as temporary.

## What chat history is keyed to

Sharing a store is not the same as sharing a history list. Each conversation is
stored against a user identity, an organization, and the Office app it was
created in. The list shows only the conversations that match all three for the
session in use.

In a third-party platform deployment without a Claude account sign-in, the
connection must match too: the gateway URL, Foundry resource, Google Cloud
project, or AWS account. See
[Change or update your gateway connection](/docs/office-agents/third-party-platforms#change-or-update-your-gateway-connection).

When users sign in with a Claude account, that account is the identity. That
includes deployments managed from the Enterprise Admin Console. In other
third-party platform deployments there is no Claude account, so the identity
comes from the Microsoft Entra ID sign-in already present in Office, as a
one-way hash of the directory object ID. The history key holds nothing about
the user in readable form. The hash is the same for that user on every device, and
usage events include it, as described in
[What leaves the device](#what-leaves-the-device).

Office builds without support for nested app authentication cannot supply the
Entra ID sign-in the add-in reads, and other builds sometimes fail to supply
it. When Office fails, the add-in uses the hash it saved in local storage the
last time Office supplied the sign-in. If Office has not supplied it since that
local storage was created, Claude for M365 falls back to a per-installation
identifier, also kept in local storage. It is the same random device identifier
that model requests, feature-flag requests, and usage events carry.

Conversations saved under that identifier stay on that device but belong to
the installation, not to the directory account. Once Office supplies the
sign-in, the add-in stops listing them. They remain on disk, and the add-in
does not move them to the Entra ID sign-in.

The table below gives the result for each case.

| Situation | Result |
| - | - |
| A user signs out of Claude and signs back in | In Excel, PowerPoint, and Word, the same conversations. Signing out does not change the identity. Outlook conversations in the same storage are deleted. See [Outlook data deleted when a sign-in ends](#outlook-data-deleted-when-a-sign-in-ends) |
| A different person signs in to Office on that device | They see their own conversations, not the previous user's. Where Office doesn't supply the Entra ID sign-in, both people can resolve to the same identity and share one list |
| The same person opens the add-in on a second device | No conversations. Storage is per device and does not sync |
| A user's organization changes, such as joining or leaving a team plan | Earlier conversations stop appearing. They remain on disk under the previous organization |
| A third-party platform deployment without a Claude account sign-in changes its connection, such as to a new gateway URL | Earlier conversations stop appearing until the earlier connection is used again. They still count toward the [50 that each app keeps](#data-retention), so the oldest are deleted as new ones are saved. Signing out to change the connection [deletes Outlook conversations](#outlook-data-deleted-when-a-sign-in-ends) |
| A deployment moves between a Claude account sign-in and a third-party platform, in either direction, other than the move in the next row | Earlier conversations stop appearing. They remain on disk under the previous identity, and the add-in has no path to reach them |
| A third-party platform deployment moves to the Enterprise Admin Console | After a member connects, conversations made through that same connection move to their Claude account the next time the add-in loads. Conversations tied to a Microsoft account wait until Office confirms that account. Conversations made through any other connection stop appearing and remain on disk. Signing out first, as the [member steps](/docs/office-agents/admin-console#sign-in-as-a-member) ask, deletes all Outlook conversations in the same storage |

Changing connection mode is an identity change, and the history list follows
the identity. It deletes nothing in Excel, PowerPoint, or Word. Outlook
conversations can be deleted, as described in
[Outlook data deleted when a sign-in ends](#outlook-data-deleted-when-a-sign-in-ends).

One store derives identity differently from chat history. The Outlook writing
style guide has no per-installation fallback. Where there is neither a Claude
account sign-in nor an Entra ID identity that Office can read, the add-in has no
per-user key to mark a style guide with. There it does not learn a writing style
from sent mail, does not offer the "Learn my writing style" button, and does not
send a style guide an earlier version built. Text the user types into the
Writing style field still works.

## Data retention

The table below shows how long Claude for M365 keeps each kind of local data.
Users can also delete their saved conversations at any time, as described after
the table.

| Store | Retention |
| - | - |
| `claude-chat-history`, `claude-chat-history-second` | In each, the 50 most recent conversations per user, per organization, per Office app. The add-in deletes older conversations automatically |
| Any store | When the browser profile runs out of storage quota, the oldest conversations are deleted to make room. In Office on macOS and in Safari, none are deleted this way: a conversation that no longer fits stops being saved, so messages after its last save are not kept |
| `claude-memory` | A note is kept until it is deleted or the browser profile is wiped. Claude can delete a note, for example when the user asks it to forget something. When Claude saves a note, the chat shows a notice with an Undo button, which removes the note or restores its earlier text. There is no setting to view or delete notes, and deleting saved conversations does not delete notes |
| `claude-office-inflight` | Each record is deleted when its tool call ends, or when the user stops Claude, starts a new chat, or opens a saved conversation. It is also deleted while Claude waits for the user to answer a question or approve an action, and written again afterwards. If Office or the add-in closes or reloads during the call, the record is deleted the next time a Claude for M365 add-in that uses the same store opens, once more than 10 minutes have passed since the call began |
| Crash-detection data from versions of December 3 to 7, 2026 | Those versions also kept one record in `claude-office-inflight` for each open pane, and left one marker in local storage for each pane that closed. A record held a random ID, the Office app, when the pane loaded and last updated the record, whether it was visible, and what it was doing, including the name of a running tool call. It also held whether a script that Claude ran had used one group of the add-in's PowerPoint helper functions, whether the pane held a browser lock, and whether the browser had announced that the pane was closing. A marker held only the random ID. Neither held document, conversation, or account details. Current versions keep neither, and delete any they find each time a Claude for M365 add-in that uses the same store opens |
| `claude-office-snipped-results` | Content that an earlier version of the add-in left here is deleted when the user starts a new chat, deletes all chats, or opens a saved conversation, and the first time in a new chat that Claude moves content out of its working context or asks for moved content back. In Excel, PowerPoint, and Word on macOS, the add-in can delete the whole store when the browser profile runs out of storage quota, to make room for conversations. Saved conversations are not affected, because each saved conversation holds its own copy of that content. Local storage holds the time of the add-in's last attempt to delete this store |
| Claude for Outlook data | Also deleted at a sign-out or an account switch. See [Outlook data deleted when a sign-in ends](#outlook-data-deleted-when-a-sign-in-ends) |
| Sensitivity label list in local storage | Removed when the user signs out. A list that is 7 days old is removed the next time the add-in reads it |
| Everything else | Kept until the user deletes it or the browser profile is wiped |

Users clear their own conversations from the add-in's settings. Under "Chat
history", "Delete all" removes every saved conversation for that user in that
Office app and starts a new chat. In Claude for Outlook, "Delete all" also
deletes what Claude has learned about the user's writing, as described next.

In Claude for Outlook, users can also delete what Claude has learned about their
writing. Under "Writing style" in the add-in's settings, "Delete what Claude has
learned about my writing" does the following on that device:

* Deletes the user's writing style guide, scratchpad, saved edits to drafts, and
  draft preferences from `claude-mail-style`.
* Empties the Writing style field, including text the user typed there.
* Removes from the Instructions field the draft preferences summary, unless its
  marker lines or the summary's opening words have been edited, or a line has
  been added between them, and the writing-style note that versions from
  April 13 to 17, 2026 added, with anything else between that note's marker
  lines.
* Stops a read of sent mail that is in progress, or keeps it from saving
  anything.
* Starts a new chat, because the open one holds scratchpad text. A chat that is
  open in another pane stays open, and can no longer save the scratchpad if it
  had read it.

It does not delete memory notes, or saved conversations, which can hold
scratchpad text and proposed writing style changes from earlier messages. It
cannot delete anything already sent to the model endpoint.

Where several users share a browser profile, data stored under another user's
key stays. The Writing style and Instructions fields are shared by all of them,
so both are changed for all of them. Data stored while the add-in had no
per-user key is deleted too, because it may be this user's.

If Office has not yet told the add-in which user is signed in, the add-in cannot
tell whether data stored under an earlier Office identity is this user's. If
that identity has data, the add-in leaves it and says that some of it could not
be deleted. The user can close and reopen the add-in, then delete again.

Apart from the sensitivity label list, there is no expiry by age. There is also
no administrator-configurable retention window.
Claude for M365 also does not inherit custom data retention settings configured
for your organization. If your policy requires a retention limit on this data,
the practical control is the device profile lifecycle, such as roaming-profile
cleanup or reimaging, rather than a setting in the add-in.

### Outlook data deleted when a sign-in ends

At a sign-out or an account switch, the add-in deletes Claude for Outlook data
from the storage that it is using. Deleted data cannot be recovered, because
no server keeps a copy to restore it from. The add-in deletes the following:

* Saved Outlook conversations and their attachments.
* The writing style guide, scratchpad, saved edits to drafts, and draft
  preferences in `claude-mail-style`.
* The text in the Writing style field, and the text that Claude added to the
  Outlook Instructions field.
* Everything in `claude-office-snipped-results` except the time of that deletion.

Conversations in Excel, PowerPoint, and Word are kept, and so are memory notes.
The table below shows when the deletion happens.

| Event | When the data is deleted | Whose data is deleted |
| - | - | - |
| The user signs out in Outlook, or in an Office app that shares its storage | Immediately, after the user confirms | Every user's |
| A different Claude account opens Claude for Outlook, and the previous account left conversations or writing style data | When the user selects "Delete and continue". Selecting "Use another account" signs out and deletes nothing | The previous account's |

The Writing style and Instructions fields are shared by all users of the
storage, so a deletion can change them for the signed-in user too.

A deletion that is interrupted is tried again when a task pane next opens, up
to five times. An account switch is noticed only if the previous account was
signed in on a version of the add-in that has this behavior.

If a Claude account sign-in is revoked, expires, or ends on a network failure,
nothing is deleted until one of the two events in the table happens. On a third-party platform connection, only signing out deletes this data, unless the organization manages the add-in from the Enterprise Admin Console. Both events apply to its members.

In Claude for Government, only signing out deletes this data.

## What leaves the device

The table below covers each category and its destination, so you can scope a
review to the paths that carry content off the endpoint.

| Data | Where it goes |
| - | - |
| Conversation text, attachments, and the document content Claude is asked to work with | The model endpoint your deployment is configured for. In third-party platform deployments that is your own Vertex AI, Bedrock, Azure, or gateway endpoint |
| Files that a user attaches, with a Claude account sign-in | Uploaded to Anthropic with the user's Claude sign-in when the user attaches them, before the message is sent. Each file expires 28 days after the add-in uploads it. If Anthropic does not accept an expiry for the user's organization, the add-in uploads the file with no expiry. The add-in does not delete files itself. Earlier versions of the add-in set no expiry on the files they uploaded. The add-in started setting an expiry on September 15, 2026. If the organization's Claude settings turn off "Code execution and file creation", or the add-in can't read those settings, the add-in does not upload files and Claude does not run code on Anthropic's servers. The add-in reads the files on the device and sends what Claude reads from them, and attached images, to the model endpoint |
| Dictated audio, with a Claude account sign-in | Streamed through Anthropic's server at `pivot.claude.ai` to Anthropic's transcription service while the user dictates. The transcribed text returns the same way. See [Use dictation in Claude for M365](/docs/office-agents/dictation) |
| Icon search words in PowerPoint, with a Claude account sign-in | When Claude searches Microsoft's icon library, the search words that Claude writes go through Anthropic's server at `pivot.claude.ai` to Microsoft's icon service. The add-in asks Claude for a single noun, such as "chart", but does not limit what Claude writes, so the words can reflect the conversation or the presentation. The request to Microsoft does not include the user's account or email address. Icon search is not available in third-party platform deployments. Earlier versions of the add-in offered it there too |
| Chat history, uploaded skills, and connector registrations | Not synced between devices and not backed up on any server. The exception is a skill that a user saves with **Save to claude.ai**, which the add-in stores in the user's Claude account and not in `claude-local-skills`. That option appears only when the add-in connects to claude.ai with a Claude account. The add-in still sends the contents of chat history and skills to the model endpoint when Claude uses them, as the rows above describe. Every chat request includes the name and description of each skill that is turned on. With a Claude account sign-in, it also includes the name and description of each plugin the user has turned on, with the names of its skills and connectors, and the organization's Claude settings can turn skills off, which stops both. When Claude uses a skill, the add-in also sends the skill's instructions and Markdown files. With a Claude account sign-in, files attached in a chat are also uploaded to Anthropic, unless code execution is off |
| Claude for Outlook writing style guide, draft preferences, and scratchpad | Not synced between devices and not backed up on any server. The add-in reads sent mail to build the style guide only when the user has just agreed to it, once for each agreement, and stores no standing agreement. It asks during setup if Claude can already reach the mailbox. Wherever the add-in has a per-user key to mark the guide with, as described in "What chat history is keyed to", Settings has a "Learn my writing style" button under Writing style. The button first says what Claude will read, and the read runs after the user confirms. Learning the style again takes the same button and the same confirmation. Nothing else starts this read: not loading the add-in, a new chat, a change of user, a timer, or an earlier attempt that failed. To build the guide, the add-in sends recent sent mail, with the first recipient's address of each message, to the model endpoint. Earlier versions built the guide without asking. When the chat pane finds such a guide and can tell that it is this user's, it asks whether to use it or delete it, and reads nothing either way. A guide that it cannot tell is this user's, such as one whose Voice pattern or Notes lines the user has edited, stays in the field and is not sent, and Settings says so. If the user has removed enough of a guide's labelled lines, the add-in treats what is left as the user's own text and sends it with chat requests. Learning draft preferences from the user's edits to drafts is off unless Anthropic turns it on. While it is on, the add-in saves the user's edits to drafts on the device, sends them to the model endpoint to build the draft preferences, and adds a summary of the draft preferences to the Instructions field in Settings. Turning it off does not delete edits to drafts or draft preferences already saved on the device, and does not remove a summary already added to the Instructions field. The user can delete that summary in Settings. When the user says in chat how drafts should sound, Claude can propose a change to one line of the Writing style field, or to one sentence of a long line. A card shows the new text and the text it replaces, and the change is saved only if the user allows it. Proposing or saving a change does not start a read of sent mail. Claude does not propose changes if the user has turned off "Let Claude suggest improvements" under Instructions in Settings. Every Outlook chat request includes the Instructions field and any text the user wrote or allowed in the Writing style field. It includes a guide built from sent mail only for the user who agreed to build it or to use it. Versions of the add-in from April 13 to 17, 2026 wrote a short writing-style note into the Instructions field between two marker lines, and chat requests leave that note out. The add-in puts the draft preferences summary on one line between two marker lines. While learning draft preferences is off, chat requests leave out a summary that is still in that form. If those lines have been edited, the add-in may not recognize the summary, and then sends it with the rest of the Instructions field. Every message the user sends in Outlook includes the scratchpad. The user can delete this data from the device, with the exceptions described in [Data retention](#data-retention) |
| Sign-in credentials | To the services the sign-in is for, with two exceptions described last. A Bedrock sign-in sends the Entra ID token to AWS, which exchanges it for short-lived credentials. A Claude account token also goes to `claude.ai` with feature-flag requests. While the user dictates, it also goes to Anthropic's server at `pivot.claude.ai`, which uses it to open the connection to Anthropic's transcription service. The exceptions: a credential that you put in the query string of the manifest URL also reaches Anthropic's server at `pivot.claude.ai` each time the add-in loads, and the server's request logs record it. A Vertex AI sign-in also returns Google's one-time authorization code to `pivot.claude.ai` in the query string, where request logs can record it. The code cannot be exchanged for a token without your OAuth client secret, so keep the client secret out of the manifest URL query string too. See [Keep credentials out of the manifest URL query string](/docs/office-agents/third-party-platforms#keep-credentials-out-of-the-manifest-url-query-string) |
| Identifiers on model requests | Each request for a model response carries the name of the add-in, a random identifier for the device, and a session ID. For a chat message, the session ID is the conversation's ID. The add-in also sends helper requests to the same endpoint. In every Office app, they summarize a long conversation, write the status line shown while Claude thinks, and, when memory is on, check an entry before Claude saves it. In Word and PowerPoint, they check how the document or a slide looks after Claude edits it, and in Word they also check Claude's reasoning before it edits legal language. In Outlook, they rewrite a passage the user selects in a draft, learn the user's writing style from recent sent mail each time the user agrees to it, and, while learning draft preferences is on, learn draft preferences from the user's edits to drafts. Each helper request carries a session ID made from the kind of helper request, the device identifier, and the date in UTC, so helper requests of one kind from one device on one day share a session ID. With a Claude account sign-in, requests also carry the user's account ID. In third-party platform deployments, requests carry no account ID and no email address. The short test requests that the add-in sends to check which models and features your endpoint supports, such as web search and code execution, carry none of these values |
| Feature-flag requests | In every deployment, the add-in asks `claude.ai` which features to show. Each request includes the device identifier, the Office app, and, when the user is signed in to Office, the Entra ID tenant ID. With a Claude account sign-in, it also includes the user's email address, account ID, and organization ID. In every deployment, the add-in sends a usage event for each feature variant it showed. With a Claude account sign-in, the add-in also sends each variant it showed directly to Anthropic, with the organization ID |
| Usage events | Sent to Anthropic's server at `pivot.claude.ai`, which forwards them to Anthropic's event logging service. Each event has a name and properties such as counts, durations, the model, and the Office app with its platform and version, with the device identifier and an ID for the task pane session. With a Claude account sign-in, events also carry the account and organization IDs. Before sending an event, the add-in removes the fields known to carry file names, file paths, error text, and the names of your connectors and their tools. The filter matches field names, so it does not remove such text from a field it does not name. Events that load an Excel workbook or a PowerPoint presentation carry an unsalted hash of the file's path or address. With a Claude account sign-in, a user can rate a response and add a comment. The comment reaches Anthropic's server, which forwards the comment's length but not its text. When a user types a job role that is not on the list, the server forwards that the user chose Other, but not the text |
| Identifiers from Office on usage events | When the user is signed in to Office, usage events also carry the Entra ID tenant ID, the domain of the user's email address, and the hash described in [What chat history is keyed to](#what-chat-history-is-keyed-to). The hash is unsalted, so anyone who knows the user's Entra ID object ID can match it |
| Outlook app and browser details on usage events | In Outlook, most events name which Outlook app is in use. Events sent when one of the add-in's databases is created, opens slowly, opens without its tables, or refuses to open, or when a page stops using one until the page reloads, carry the browser's family, such as Edge, and its major version. The event sent when an operation on saved chat history fails, such as a read, a save, or a delete, carries the browser's family. These events keep nothing else of the browser's user agent |
| Storage figures on a usage event | When an operation on saved chat history fails, such as a read, a save, or a delete, and the browser reports its storage estimate, the event for that failure carries two byte counts, unrounded, as the browser estimates them: how much the add-in has stored in the browser, and the most the browser lets it store |
| Memory figures on a usage event | The event sent when the browser cannot copy a conversation into storage carries the device's RAM as the browser rounds it, such as 8 GB, and the most memory the browser lets the add-in's scripts use, in 1 GB bands from under 1 GB to 4 GB or more. Only browsers built on Chromium report these two figures, including the WebView2 runtime that Office on Windows uses. In other browsers, including the one Office uses on Mac, the event gives them as unknown |
| Error reports sent to Sentry, with a Claude account sign-in | The user's account ID, the type of error, where in the add-in's code it happened, the name of the tool that failed, and other details about what failed, such as IDs and counts. A report also lists the hosts the add-in contacted, which can include a connector's host, and the add-in pages visited before the error. It also carries the browser's user agent string whole, which names the operating system and usually the browser and its version. Before sending a report, the add-in removes the error text, a failed tool's input, and the names of files, skills, and connectors from the fields known to carry them. The filter matches field names, so it does not remove such text from a field it does not name. Until November 2026, error reports also included the text of the error and those names, which could include conversation and document content |
| Error reports sent to Sentry, in third-party platform deployments | Once the add-in has loaded the user's sign-in, each report holds only the type of error, where in the code it happened, the add-in's version, the Office app with its platform and version, the sign-in type, and the name of the built-in tool that failed. Reports sent before that point, such as those from the sign-in page, also include other details about what failed, the hosts the add-in contacted, the add-in pages visited, and the browser's user agent string |
| Crash reports | A metric sent to Anthropic counts errors that the add-in did not catch, with the Office app and its platform and no identifiers. Crash log records go with the add-in's other logs, to Anthropic or your [custom collector](/docs/office-agents/opentelemetry). A crash log record includes the type of error, any HTTP status, where in the add-in's code it happened, the add-in's version, and a session ID, but not the error text. With a Claude account sign-in, the add-in sends the log record only when the organization's settings have loaded and allow third-party analytics. In third-party platform deployments, the add-in sends it unless you manage the add-in from the [Enterprise Admin Console](/docs/office-agents/admin-console) |
| Diagnostic traces, logs, and metrics sent to Anthropic | Counts, durations, error types, the Office API call that failed, the model, request IDs, the names of built-in tools, the Office app and its platform, and a session ID. Metrics also say whether the open file is the sample file that opens when the add-in is installed and whether it is read-only. For that sample file in Word on Windows or Mac, they also give the view that Word shows it in, whether its address has changed since the add-in opened and, if so, whether the new address still looks like the sample file's, and the newest set of Word desktop APIs that this version of Word supports. In Word, they also give the file's Track Changes setting and the kind of list edit Claude attempted: a new bulleted list, a new numbered list, or an item added to a list. For a new list, they also say whether Word accepted the list's style and whether the new paragraphs came out as one list, each from a fixed set of values. In Outlook, when the user presses the button that opens or inserts an email draft that Claude wrote, and the draft isn't already saved in the mailbox, they also give the size of the draft's HTML as one of five ranges, whether it has a table, whether it has a bulleted or numbered list, and whether the add-in changed how its lines are written to fit Outlook's size limit. Traces also carry the Office version and, with a Claude account sign-in, the organization ID. Before sending traces and logs, the add-in removes every field that is not on an allowlist, so they exclude conversation text, document contents, file names, and the names of your connectors and their tools. Before sending metrics, the add-in removes a list of fields that includes file names and connector names |
| Diagnostic traces sent to Anthropic's API, with a Claude account sign-in | The add-in can also send its traces, with fewer fields, to `api.anthropic.com`. Those requests carry the user's Claude account token, which identifies the account. The add-in sends them only once it has loaded the organization's settings and they name no custom collector, and Anthropic's records show that the organization is not HIPAA-regulated. Claude for Government does not send them |
| Telemetry sent to a custom OpenTelemetry collector you configure | A collector set in the claude.ai admin console, in the manifest, in Entra ID claims, or by your bootstrap endpoint receives prompt content and tool inputs and outputs, as [What the collector receives](/docs/office-agents/opentelemetry#what-the-collector-receives) describes. That path skips the allowlist filter by design. A collector named in an administrator-managed settings document, such as the one the Enterprise Admin Console delivers, receives only the kinds of content that document selects, and no conversation or tool content if it selects none. While the add-in has a custom collector's settings loaded, traces and logs go only to that collector, and metrics still go to Anthropic. Until a collector set in the claude.ai admin console has loaded, and after a read of it fails until a later read succeeds, traces and logs go to Anthropic through the allowlist filter, as [Claude Enterprise organizations](/docs/office-agents/opentelemetry#claude-enterprise-organizations) describes. Once the add-in has loaded a collector address that it refuses, as [Address format](/docs/office-agents/opentelemetry#address-format) describes, it sends no traces or logs, to that collector or to Anthropic. Metrics are not affected. See [Audit and observability](/docs/office-agents/enterprise-readiness#audit-and-observability) |
| Office's language on a metric | Sent to Anthropic with the add-in's other metrics. In Word, the metric that counts Claude's edits says, for an edit to a list, which language Office's menus are in: a two-letter code with no region for the languages the add-in lists, and otherwise only `other` or `unknown`. No other metric carries it, and neither do usage events or the traces and logs sent to Anthropic. The metric value that says what Word's error message matches can show that Word's messages are in English |
| What Word's error message matches, on a metric | Sent to Anthropic with the add-in's other metrics. When Word refuses an edit that Claude makes with its text or list editing tools, or a suggestion from Claude, the metric that counts it says, from a fixed set of values, which sentence or error code on a fixed list Word's error message matches. Word translates its messages, so a matched sentence also shows that they're in English. For any other message, it says only that the message isn't on the list, or that it's an error code that isn't on the list. The metric doesn't include the message itself. Edits that Claude makes by running a script aren't counted this way. No other metric includes this, and neither do usage events or the traces and logs sent to Anthropic |
| How a draft goes into an open email, on a metric | Sent to Anthropic with the add-in's other metrics. In Outlook, when the user presses Insert on an email draft that Claude wrote, the metric that counts the press says, from fixed sets of values, whether the email being written is HTML or plain text, or that Outlook didn't say, and which Office call put the draft's text in or was refused. It also says, in broad ranges, how long before the press Outlook last reported that another item was open, or that it hasn't since the add-in loaded, and, in classic Outlook for Windows, which range of builds Office's build number falls in. Usage events and traces don't include these labels. They do include Office's version |
| Which limit a draft that didn't open is over, on a metric | Sent to Anthropic with the add-in's other metrics. In Outlook, when the user presses Open on an email draft that Claude wrote and Outlook doesn't open it, the metric that counts the press can say, from a fixed set of values, which of these the add-in counts as over Outlook's limits: the subject, the number of recipients, one recipient's name or address, or the draft's HTML. Usage events and traces don't include this label |
| Whether a saved draft that didn't open still exists, on a metric | Sent to Anthropic with the add-in's other metrics. In Outlook, when the user presses Open on a draft that Claude saved in the mailbox and Outlook refuses to open it, the add-in asks Microsoft Graph whether the draft still exists. If Graph doesn't say that the draft is gone, the metric that counts the press says whether Graph said that it still exists or the add-in couldn't find out. Usage events and traces don't include this label. If Graph says that the draft is gone, the metric and usage events say so |
| Details of Claude's scripts and failed tool calls, on diagnostic traces | For Office.js scripts that Claude asks to run in the Excel add-in's chat, including some that the user then declines, whether the script's text contains `.charts`. For a failed tool call in any add-in, where the error reports them, the Office API's error code, from a fixed list or `other`, and whether the error came from a chart object. These fields hold only those fixed values, never the script or the error's text. They go wherever the add-in sends its other traces. A collector named in an administrator-managed settings document also gets them on log records, even with traces off. The `agent.tool_execution` table in [Configure a custom OpenTelemetry collector](/docs/office-agents/opentelemetry) lists them |
| The pane's height on a metric | The add-in sends these values to Anthropic with its other metrics. The metric that counts permission prompts shown in the conversation says how tall the add-in's pane and the conversation in it are, each as one of a few ranges of pixels, and how much of the prompt's heading and buttons is in view. It also says how the prompt's buttons are laid out and whether the prompt is of a more sensitive kind: one that shows a tool's input, carries a security warning, or lists a destructive or security-flagged operation or a search of the mailbox. The metric that counts answered prompts says whether the answer came from a mouse, finger, or pen, from a key pressed on one of the prompt's buttons, or from a key pressed elsewhere in the pane. It also says whether the Enter key was pressed while the prompt was open and no control in the pane had the keyboard's focus. These are fixed values, never the prompt's text. No other metric carries the heights, how a prompt was answered, or whether Enter was pressed, and neither do usage events |
| Browser, memory, and storage details on metrics | Sent to Anthropic with the add-in's other metrics. Metrics for a database that is created, opens slowly, opens without its tables, or refuses to open, for a page that stops using one until the page reloads, and for a failed operation on saved chat history, carry the browser's family. For a database that refuses to open, and for a page that stops using one, they also carry the browser's major version. The metric for a conversation that the browser could not copy into storage carries the device's RAM as the browser rounds it, and the memory limit for the add-in's scripts in 1 GB bands. When the browser refuses to save a chat for lack of room, a metric carries how much the add-in has stored in the browser, in broad ranges, not exact figures. No metric carries the storage byte counts |

When you
[manage the add-in from the Enterprise Admin Console](/docs/office-agents/admin-console),
members sign in with a Claude account. The following applies to them:

* Feature-flag requests, usage events, and the session records that Sentry
  keeps, which count sessions and crashes, carry the identifiers described for
  a Claude account sign-in.
* The identifiers on these members' model requests include no account ID and no
  email address. With Microsoft sign-in, the token that the add-in sends to your
  gateway or Foundry resource identifies the member.
* Once a member has connected to your provider, error reports follow the row for
  third-party platform deployments. Before that, they follow the row for a
  Claude account sign-in.
* Files that these members attach are not uploaded to Anthropic, and dictation
  and icon search are not available to them.
* The add-in does not send these members' diagnostic traces to
  `api.anthropic.com`.
* Your organization's setting that turns off third-party analytics does not
  apply to these members.

Until September 23, 2026, Anthropic's server sent usage events to Segment, a
third-party analytics service. These included the text of rating comments and
any job role a user typed during onboarding or in a later survey.

With a Claude account sign-in, the add-in stops sending error reports and most
usage events for an organization whose Claude settings turn off third-party
analytics. Usage events go to Anthropic rather than to a third party. The
add-in applies the setting once it has loaded the organization's settings, so
events from before that point, such as those during sign-in, can still be sent.

The setting does not stop the following:

* A small set of usage events that can stay on after the add-in loads the
  organization's settings. These carry no conversation content, file contents,
  or file names.
* Session records sent to Sentry before the add-in has loaded the organization's
  settings. These records count sessions and crashes. They can include the
  user's account ID, and the add-in sends each with the browser's user agent
  string.
* Feature-flag requests, and the feature variants the add-in sends directly to
  Anthropic.
* The identifiers on model requests.
* The traces, logs, and metrics sent to Anthropic, other than crash log records.

In third-party platform deployments, including those managed from the
Enterprise Admin Console, no add-in setting stops usage events or error reports.
You can block the Sentry host listed in the
[network allowlist](/docs/office-agents/third-party-platforms#network-allowlist).
Blocking it does not stop the crash reports sent to Anthropic.

## Chat history and skills missing after a Microsoft 365 update on Windows

After the September and October 2026 Microsoft 365 updates for Windows,
Version 2608 and 2609, Office can open the Claude add-in on a new, empty
storage folder. The add-in then no longer lists earlier chat history or
uploaded skills, and it can ask the user to sign in or show its first-run
screens again. The Instructions field in
Settings is empty too, and in Outlook so is the Writing style field. Nothing is
deleted: the earlier data stays on the device in the folder Office used before,
but the add-in can't reach it and support can't restore it into the add-in.
The add-in can also open with empty storage after a later update.
Anthropic is working with Microsoft on this behavior. In the meantime, these
are the best options:

* Don't clear the Office add-in cache. Clearing it deletes the earlier data.
* Save uploaded skills you rely on to your Claude account: in the **Skills**
  menu, hover over a skill you uploaded and click the cloud icon, **Save to
  claude.ai**. The icon appears only when the add-in connects to claude.ai
  with a Claude account. In third-party platform deployments, including those
  managed from the Enterprise Admin Console, and in Claude for Government,
  there is no cloud icon, so keep the original file of each skill you upload,
  and copy the text of a drafted or edited skill from **Edit skill**.
* Keep a record of any conversation you need with **⋮ > Download Transcript**.
  You can't load the file back into the add-in. For a long conversation, the
  file can hold summaries in place of some earlier messages.
* Keep a copy of your Instructions in a document, so that you can enter them
  again after an update empties them. Each Office app keeps its own: in each
  app you use, open **⋮ > Settings** and copy the text under **Instructions**.
  In Outlook, also copy the text under **Writing style**.
* Ask your IT team to restore the earlier store with the steps below.

### Restore the earlier store on Windows

These steps are for IT administrators, run on the affected PC in a PowerShell
session signed in as the user. They copy the earlier store and leave its own
folders unchanged. They rename the current store's folders rather than replace
them, so the swap can be undone. Undoing the swap takes the copies out of the
add-in, with anything the user created in them, as
[Undo the swap on Windows](#undo-the-swap-on-windows) describes.
The add-in reads one store at a time, so while the earlier store is in
place, chats created since the update don't appear.

The steps restore only the add-in's IndexedDB databases: chat history, uploaded
skills, and the other databases listed in
[What Claude for M365 stores](#what-claude-for-m365-stores). They do not
restore settings, which the add-in keeps in local storage. Settings include the
text in the Instructions field and, in Outlook, the Writing style field. The
steps leave the current local storage as it is, so settings entered since the
update stay, and the user enters earlier ones again, from a copy if they kept
one.

In a third-party platform deployment without a Claude account sign-in, earlier
conversations can stay unlisted after the swap, for any of these reasons:

* They were saved under a per-installation identifier, which
  [What chat history is keyed to](#what-chat-history-is-keyed-to) describes. The
  update gave the add-in a new local storage with a new identifier, so these
  conversations stay on disk but the add-in doesn't list them.
* They were saved under the Entra ID sign-in, and Office has not supplied the
  sign-in since the new local storage was created. The add-in lists them once
  Office supplies it. An Office build without nested app authentication never
  does, as [What chat history is keyed to](#what-chat-history-is-keyed-to)
  describes.
* They were saved under a different connection, such as an earlier gateway URL.
  The add-in lists them when that connection is used again. Signing out to
  change the connection
  [deletes Outlook conversations](#outlook-data-deleted-when-a-sign-in-ends),
  including restored ones.

Leave the current Local Storage folder in place, and don't copy the earlier one
over it. Local storage is one database for the whole browser profile, so the
earlier folder also holds the earlier sign-in, if there was one, and the data
of every other address that uses the profile.

**1. Back up and list the stores**

Close every Office app, including Outlook, and run the export script from
[Export a user's data before a device is rebuilt](#export-a-user%E2%80%99s-data-before-a-device-is-rebuilt)
with an output folder outside the Office folder. Use a new one each time,
because the script replaces an earlier export. Then list every folder
under `%LOCALAPPDATA%\Microsoft\Office\16.0\Wef\webview2` whose name
starts with `https_pivot.claude.ai_0`, with its size and most recent
write:

```powershell theme={null}
Get-ChildItem -Recurse -Depth 8 -Directory -Force "$env:LOCALAPPDATA\Microsoft\Office\16.0\Wef\webview2" |
  Where-Object Name -like 'https_pivot.claude.ai_0*' |
  ForEach-Object {
    $files = Get-ChildItem -Recurse -File -Force $_.FullName
    $newest = ($files | Sort-Object LastWriteTime -Descending | Select-Object -First 1).LastWriteTime
    "{0}`n  {1:N0} bytes, newest file {2}" -f $_.FullName, ($files | Measure-Object Length -Sum).Sum, $newest
  }
```

A store in the older format is a pair of folders whose names end in
`.indexeddb.leveldb` and `.indexeddb.blob`. The WebView2 runtime may
instead keep a store in the newer format: one folder named exactly
`https_pivot.claude.ai_0` inside an `IndexedDB` folder.

The export script copies only stores in the older format, and it can skip
one that it doesn't recognize. Before you open any Office app, also copy
every listed folder, with everything in it, into the output folder. Use one
new subfolder for each `IndexedDB` folder, and note the path it came from.

[Treat the output folder as a secret](#sign-in-and-credentials).

The listing also shows `.blob` folders, and names that end in `.bak` if
these steps were run before. Compare the `.indexeddb.leveldb` folders and
any folders named exactly `https_pivot.claude.ai_0`: the earlier store is
the one last written just before the history stopped appearing. If it is
a folder named exactly `https_pivot.claude.ai_0`, these steps can't
restore it, so stop here.

**2. Find the folder Office uses now**

Open only the affected Office app and the Claude pane, send a test
message, and with the pane still open run:

```powershell theme={null}
Get-CimInstance Win32_Process -Filter "Name='msedgewebview2.exe'" |
  Select-Object -ExpandProperty CommandLine |
  Select-String -SimpleMatch 'Wef\webview2'
```

The `--user-data-dir` value in the output is the folder in use. Its store
is in the `Default\IndexedDB` folder inside it. A store in the older format
is the `https_pivot.claude.ai_0.indexeddb.leveldb` folder, with attachments
in the matching `https_pivot.claude.ai_0.indexeddb.blob` folder. A store in
the newer format is the folder named exactly `https_pivot.claude.ai_0`.

**3. Swap in the earlier store**

Close every Office app again. In that `Default\IndexedDB` folder, check
that no name ends in `.bak`. If one does, folders from an earlier swap are
still there: stop, and don't rename or copy anything.

Then add `.bak` to the name of each of these folders that is there:

* `https_pivot.claude.ai_0.indexeddb.leveldb`
* `https_pivot.claude.ai_0.indexeddb.blob`
* `https_pivot.claude.ai_0`

The last one holds a store in the newer format. If you copy the earlier
store's folders in beside it, the WebView2 runtime can delete that store
the next time the Claude pane opens. Check that each rename worked before
you copy anything in. If one fails, remove `.bak` from the folders you
renamed in this step, and stop.

Then copy the earlier store's `.leveldb` and `.blob` folders in under
their original names.

Open the Office app and the Claude pane: the earlier skills
appear, and so do the earlier chats. In a third-party platform deployment,
some chats [can stay unlisted](#restore-the-earlier-store-on-windows).
Have the user download the transcripts they
need right away and, where the **Skills** menu offers **Save to
claude.ai**, save each uploaded skill there, because Office can change the
folder again after a later update.

While the swap is in place, the copied folders hold the earlier chats and
skills and everything the user creates from then on, and the renamed
folders hold the chats and skills created between the update and the swap.

### Undo the swap on Windows

Undoing the swap takes the earlier chats and skills out of the add-in again,
along with those the user created or changed while the earlier store was in
place. You can't always put that work back, so first have the user download the
transcripts they need and save each skill to claude.ai, where it stays.

Where the menu doesn't offer **Save to claude.ai**, the user can upload each
skill's original file again with **Upload skill**. A skill that Claude drafted
or that the user edited has no up-to-date file, so have the user copy its text
before the undo: in the **Skills** menu, hover over the skill and click the
pencil icon, **Edit skill**.

The menu offers none of these actions if your organization turns off skill
authoring, such as with `skills.authoring` in
[`disabled_features`](/docs/office-agents/third-party-platforms#admin-feature-controls)
or on the Enterprise Admin Console's Office Agents page. In that case, keep the
folders that you move below.

**1. Check for the renamed store**

Close every Office app and go to the `Default\IndexedDB` folder where you
renamed the folders. If it has neither
`https_pivot.claude.ai_0.indexeddb.leveldb.bak` nor
`https_pivot.claude.ai_0.bak`, stop, and don't move or rename anything.

**2. Move the swapped-in store out**

Create a folder on the same drive, outside the Office folder. Move into it
every folder whose name starts with `https_pivot.claude.ai_0` and doesn't
end in `.bak`, including any that appeared during the swap. If a move
fails, try it again, and don't continue until none is left.

**3. Rename the folders back**

Remove `.bak` from the renamed folders. If a rename fails, try it again,
and don't move any more folders. Check that no name ends in `.bak` before
you open an Office app.

The moved folders hold a copy of the earlier store and the only copy of what the
user created during the swap. That includes chats, skills, connector tokens, and
Claude's memory notes. In Outlook, it also includes the learned writing style,
draft preferences, and scratchpad. A downloaded transcript isn't a backup of the
memory notes or those Outlook items.

[Treat the folders as a secret](#sign-in-and-credentials). Signing out doesn't
delete anything in them. Delete them only after the user confirms that they no
longer need anything in them.

If the moved folders include a `.leveldb` folder, you can put that store back.
Use that folder and any moved `.blob` folder as the earlier store, and follow
every step under
[Restore the earlier store on Windows](#restore-the-earlier-store-on-windows)
again, because Office can change its folder after an update.

A moved folder named exactly `https_pivot.claude.ai_0` holds a store in the
newer format, which those steps can't restore. Don't copy it in.

## Export a user's data before a device is rebuilt

The `claude-for-msft-365-install` plugin includes read-only export scripts for
macOS and Windows. They read Office's storage and write only to the folder you
name, and running them with no arguments reports what was found without copying
anything. See
[Deploy the add-in for your organization](/docs/office-agents/third-party-platforms#deploy-the-add-in-for-your-organization)
for installation, then run `/claude-for-msft-365-install:export-data`.

Export before any of the following:

* A device is rebuilt, reimaged, or handed to another person.
* Anyone clears the Office add-in cache on Windows. The storage sits inside the
  same `Wef` folder as the manifest cache, so deleting that folder destroys chat
  history along with the manifest.
* Roaming-profile or FSLogix cleanup runs against the user's profile.
* A browser policy such as `ClearBrowsingDataOnExit` is applied to the device.

The export doesn't cover Office on the web, on either platform, or new Outlook
on Windows. Have their users
[save their skills, transcripts, Instructions, and Writing style text](#chat-history-and-skills-missing-after-a-microsoft-365-update-on-windows).

On macOS, the script skips `claude-mail-style` and `claude-chat-history-second`.
To keep them, close Office and also copy each app's storage folder, such as
`~/Library/Containers/com.microsoft.Outlook/Data/Library/WebKit/WebsiteData`.

On Windows, the script can miss a store and still finish without an error, and
it replaces an earlier export in the same folder. Before any of these events on
a Windows device, follow these steps.

**1. Copy the stores in the Office folder**

Follow the "Back up and list the stores" step under
[Restore the earlier store on Windows](#restore-the-earlier-store-on-windows),
which copies every store in Office's `Wef\webview2` folder.

**2. Copy any folders that an undo moved out**

[Undoing a swap](#undo-the-swap-on-windows) moves a store out of the Office
folder. Search the drive for folder names that start with
`https_pivot.claude.ai_0`, and skip the Office folder and the output folder.
Copy each set you find into its own new subfolder of the output folder, and
note the path it came from.

On both Windows and macOS, keep the copies off the device and outside the user's
profile, and [treat them as a secret](#sign-in-and-credentials).

If the device is going to another person, confirm that the off-device copy holds
every folder you copied. Then delete any folders that an undo moved out and, if
it is on the device, the output folder. The add-in's own storage stays until you
remove the user's operating system profile or wipe the device, and it
[can hold credentials](#sign-in-and-credentials).

## Related

The pages below cover the deployment and security topics that reference this
data.

* [Security, admin auditability, and analytics](/docs/office-agents/enterprise-readiness)
* [Use Claude for M365 with third-party platforms](/docs/office-agents/third-party-platforms)