# Use dictation in Claude for M365
Source: https://claude.com/docs/office-agents/dictation

Speak your prompts instead of typing them in Claude for Excel, PowerPoint, Word, and Outlook.

Dictation lets you speak prompts instead of typing them. Click the
microphone icon in the chat input, speak, and see your words appear in
the composer in real time.

> [!NOTE]
>
> Dictation requires the desktop version of Excel, PowerPoint, Word, or
> Outlook. It is not available in Office on the web because browser-hosted
> add-ins cannot access the microphone. On the web, use your operating
> system's built-in dictation or your Office application's dictation
> feature instead.
>
> Dictation is also available only for organizations using direct Claude
> authentication. It is not supported when Claude for M365 connects through
> a third-party platform such as Amazon Bedrock, Google Cloud Vertex AI,
> Microsoft Foundry, or an LLM gateway. See
> [Use Claude for M365 with third-party platforms](/docs/office-agents/third-party-platforms)
> for platform support details.

## Use dictation

**1. Start listening**

Click the microphone icon on the right side of the chat input. The
placeholder changes to "Listening..." and the button highlights.

**2. Speak your prompt**

Words appear in the composer as you talk.

**3. Stop or send**

Click the microphone again to stop, or press Enter to stop and send
in one step.

To select a different microphone, hover over the microphone icon and
click the arrow that appears.

## How it works

When you start dictating, the add-in streams your audio to Anthropic's
transcription service, the same infrastructure that powers dictation in
the Claude apps. The transcribed text displays in real time in the
composer.

Nothing is transcribed on your device. Audio is streamed to Anthropic
for transcription. Audio is not retained after transcription; only the
resulting text remains in your composer.

## Why dictation is not available with third-party authentication

In third-party environments, Claude for M365 does not send prompts to
Anthropic directly. Spoken audio is effectively a prompt, so dictation
is not offered there. Use your operating system's built-in dictation or
your Office application's dictation feature instead.