# Security, admin auditability, and analytics
Source: https://claude.com/docs/office-agents/enterprise-readiness

Security architecture diagrams, OpenTelemetry audit, usage analytics, and spend tracking for enterprise admins deploying Claude for M365.

Enterprise administrators deploying Claude for Excel, PowerPoint, Word,
and Outlook can review the security architecture for their chosen deployment
mode and connect audit logs, usage analytics, and spend tracking to
existing enterprise tooling.

## Security architecture

The Trust Center publishes architecture diagrams that show how user
prompts, document content, and responses flow between the Office
add-ins, Claude, and your infrastructure. Review the diagram that
matches your deployment mode before rollout.

* **Anthropic first-party**: users sign in with their Claude accounts
  and requests go directly to Claude. See the
  [first-party architecture overview](https://trust.anthropic.com/resources?s=e3n7pvyjnxjyahmdmqujcx\&name=claude-for-excel,-powerpoint,-word:-architecture-overview-%28anthropic-first-party%29).
* **Third-party platforms**: requests route through Amazon Bedrock, Google
  Cloud Vertex AI, Microsoft Foundry, or an LLM gateway. The companion
  third-party architecture diagram is listed alongside the first-party
  one in the [Trust Center resources](https://trust.anthropic.com/resources?s=e3n7pvyjnxjyahmdmqujcx);
  filter for "Claude for Excel, PowerPoint, Word".
  [Use Claude for M365 with third-party platforms](/docs/office-agents/third-party-platforms)
  has per-mode request-flow diagrams for the [LLM gateway](/docs/office-agents/third-party-platforms#llm-gateway)
  and [Bedrock, Vertex AI, or Foundry direct](/docs/office-agents/third-party-platforms#bedrock-vertex-ai-or-foundry-direct)
  paths, plus deployment guidance.

## Audit and observability

Forward Claude for M365 activity to your existing observability stack with
a custom OpenTelemetry collector endpoint. When a custom collector is
configured, spans are exported to that endpoint without the allowlist
filter that applies to Anthropic's own collector, and include the audit
trail: session identifiers, surface, tool inputs and outputs, prompt
content, and document references. Treat the endpoint as containing
prompt and document content when scoping access controls and retention.
A collector that an administrator-managed settings document delivers,
such as the one Claude for Government delivers, receives only the
content categories the document selects, as
[What the collector receives](/docs/office-agents/opentelemetry#what-the-collector-receives)
describes.

Connector tool names are recorded as `mcp_tool` on spans and on the
`office_agent.*` log records. The text of Claude's chat replies is not
included, unless a settings document selects it.
The `tool.input` attribute on a tool span records what Claude passed to
that tool, such as a drafted email, a script, or the words of a web
search, up to the attribute size cap. A few kinds of tool call have no
tool span, as the
[span reference](/docs/office-agents/opentelemetry#span-reference) describes.

Spans sent to Anthropic's own collector are always allowlist-filtered to
strip sensitive attributes. Once the add-in has loaded a custom
collector's settings, it sends spans only to that collector. For a
collector set in the Claude admin console, traces and diagnostic logs
sent before its settings have loaded, and after a read of them fails
until a later read succeeds, take Anthropic's filtered path, as
[Claude Enterprise organizations](/docs/office-agents/opentelemetry#claude-enterprise-organizations)
describes.

If the add-in refuses a custom collector's address, as
[Address format](/docs/office-agents/opentelemetry#address-format) describes, it
sends no traces or logs, to that collector or to Anthropic.

The add-in exports its telemetry from each user's browser: the taskpane
at `https://pivot.claude.ai` posts directly to the custom collector
endpoint, so every export is a cross-origin request and the endpoint
must support CORS. The endpoint must answer the `OPTIONS` preflight
with `Access-Control-Allow-Origin` covering `https://pivot.claude.ai`
and `Access-Control-Allow-Headers` covering `Content-Type` plus any
headers you configure for the export, such as `Authorization`. It must
also return the same `Access-Control-Allow-Origin` header on the `POST`
response. The [CORS requirements for an LLM gateway](/docs/office-agents/third-party-platforms#cors-requirements)
describe the same browser behavior in more detail.

Managed OTLP ingest endpoints such as Grafana Cloud are designed for
server-to-server export and generally do not answer browser CORS
preflights, so the browser blocks the export before it sends any
authentication header. Point the collector endpoint at an OpenTelemetry
Collector that you run, configure the `cors` block on its OTLP HTTP
receiver, and have the collector forward to your backend. The collector
makes the authenticated call to your backend, so no credential needs to
appear in the export headers, which reach every signed-in user's
browser.

See [Configure a custom OpenTelemetry collector](/docs/office-agents/opentelemetry)
for the configuration keys, endpoint requirements, and full span reference.

> [!NOTE]
>
> The usage analytics and spend tracking sections below apply when users
> sign in with their Claude accounts directly. When connecting through a
> third-party platform such as Amazon Bedrock, Google Cloud Vertex AI,
> Microsoft Foundry, or an LLM gateway, usage and spend are tracked through
> your cloud provider's billing console and your gateway's logging instead.

## Usage analytics

Pull Claude for M365 usage into your own BI or reporting pipeline through
the Claude Enterprise Analytics API. The API exposes per-user,
per-surface, and per-organization aggregates.

See [Claude Enterprise Analytics API reference guide](https://support.claude.com/en/articles/13703965-claude-enterprise-analytics-api-reference-guide)
for endpoints, request shapes, and aggregation windows.

## Spend tracking

Download CSV exports of Team and Enterprise plan usage from the usage
analytics dashboard in your admin console. Exports include per-seat
and per-surface spend, making them suitable for chargeback and
financial reconciliation.

See [View usage analytics for Team and Enterprise plans](https://support.claude.com/en/articles/12883420-view-usage-analytics-for-team-and-enterprise-plans)
for the steps to generate and download a report.

## Related

The pages below cover deployment paths and plugins relevant to
enterprise admins.

* [Data storage and retention](/docs/office-agents/data-storage)
* [Use Claude for M365 with third-party platforms](/docs/office-agents/third-party-platforms)
* [Install financial services plugins for Cowork](/docs/office-agents/fsi-plugins)