# Use Claude for Excel
Source: https://claude.com/docs/office-agents/excel

An Excel add-in that integrates Claude into your spreadsheet workflow, for Pro, Max, Team, and Enterprise plans.

> [!WARNING]
>
> After the September and October 2026 Microsoft 365 updates on Windows, some
> users are missing their chat history and uploaded skills in the Claude add-in.
> Anthropic is working with Microsoft to solve this issue. In the meantime, see
> [what you and your IT team can do](/docs/office-agents/data-storage#chat-history-and-skills-missing-after-a-microsoft-365-update-on-windows).

Claude for Excel is an add-in that brings Claude into Excel. Ask questions
about open workbooks, adjust assumptions while preserving formula
relationships, debug errors, and build or populate models, all without
leaving Excel.

> [!NOTE]
>
> Claude for Excel is generally available to Pro, Max, Team,
> and Enterprise plans.

## What you can do

With Claude for Excel, you can:

* Ask questions about your workbook and get answers with cell-level
  citations.
* Adjust assumptions while keeping formula relationships intact.
* Identify and resolve errors and their root causes.
* Generate new spreadsheet models or populate existing templates.
* Work across multi-tab workbooks.
* Pull external context through connectors such as S\&P Global, LSEG,
  and Daloopa.
* Apply enabled Skills automatically while you work.

## Get started with Claude for Excel

### Supported versions

Claude for Excel runs on the following Excel builds.

* Excel on the web
* Excel on Windows with a Microsoft 365 subscription, build 16.0.13127.20296 or later
* Excel on Mac, version 16.46 or later, build 21011600 or later

Claude for Excel on Mac also needs macOS 13.3 or later. On earlier versions of
macOS, use Excel on the web in a current browser.

### Install for yourself

**1. Open the marketplace listing**

Go to the [Claude for Microsoft 365 listing on Microsoft AppSource](https://marketplace.microsoft.com/en-us/product/office/WA200010725?tab=Overview).

**2. Install the add-in**

Select "Get it now" to install.

**3. Sign in**

Open Excel, activate the add-in, and sign in with your Claude account.

### Deploy to your organization

Organization admins can deploy Claude for Excel through the Microsoft 365
Admin Center.

**1. Allow Office Store access**

In the [Microsoft 365 Admin Center](https://admin.microsoft.com), go
to Settings, Org Settings, User owned apps and services, and turn on
["Let users access the Office Store"](https://learn.microsoft.com/en-us/microsoft-365/admin/manage/manage-addins-in-the-admin-center).

**2. Open Integrated apps**

Go to Settings, Integrated apps, Add-ins.

**3. Find the add-in**

Search for "Claude for Microsoft 365" in Microsoft AppSource.

**4. Deploy**

Assign the add-in to your organization or to specific users or
groups. Share [Microsoft's deployment guide](https://learn.microsoft.com/en-us/microsoft-365/admin/manage/manage-deployment-of-add-ins)
with your team for activation steps.

> [!NOTE]
>
> If your organization uses Microsoft Entra Privileged Identity
> Management (PIM) for admin roles, the Integrated apps page does not
> recognize roles activated through PIM, so deployment fails. This is a
> [known Microsoft issue](https://learn.microsoft.com/en-us/office/dev/add-ins/resources/resources-office-add-in-known-issues),
> tracking ID 11126536. To work around it, deploy from an admin account
> with the required role assigned as permanently active rather than
> PIM-eligible. See
> [Microsoft's troubleshooting guidance](https://learn.microsoft.com/en-us/troubleshoot/microsoft-365/admin/miscellaneous/cannot-deploy-add-in-integrated-apps-menu).
> Individual users can still
> [install the add-in themselves](#install-for-yourself).

After deployment, users can activate the Claude add-in from Tools,
Add-ins on Mac or Home, Add-ins on Windows, sign in, and start working.

For environments where "Let users access the Office Store" is disabled,
deploy using the custom manifest XML file instead. Download the
[Excel manifest XML file](https://pivot.claude.ai/manifest-excel.xml),
then follow
[Deploy with a custom manifest](/docs/office-agents/word#deploy-with-a-custom-manifest)
for the upload steps. The flow is identical apart from which manifest
file you upload in Step 1.

### Connect through a third-party platform

If your organization routes AI traffic through Amazon Bedrock, Google Cloud
Vertex AI, Microsoft Foundry, or an LLM gateway, your admin can deploy
the add-in without individual Claude accounts. See
[Use Claude for M365 with third-party platforms](/docs/office-agents/third-party-platforms).

## Key features

### Understand complex models

Ask Claude to trace assumptions, explain formulas, or walk through how a
number was derived. Answers include cell-level citations you can click
to navigate to the referenced cell.

Example prompts:

* "Walk me through how the revenue number in cell C42 is calculated."
* "What assumptions drive the gross margin forecast?"

### Update values safely

Claude updates cell values while keeping formula relationships intact,
so downstream cells recompute correctly.

Example prompts:

* "Change the discount rate to 8% and update dependent calculations."
* "Flex the growth rate from 5% to 10% and show me the impact on terminal
  value."

### Build templates and models

Populate an existing template or generate a new model from a natural
language description.

Example prompts:

* "Populate this LBO template with a \$500M purchase price and 6x
  leverage."
* "Build a three-statement model from this trial balance."

### Debug errors

Locate the root cause of calculation errors and suggest fixes.

Example prompts:

* "Find the source of the #REF! error in the summary tab."
* "Trace why cell H15 is returning #DIV/0."

### Native Excel operations

Claude can sort, filter, edit pivot tables, apply conditional
formatting, and create data validation dropdowns. Ask for these
directly.

## Connectors and Skills

Claude for Excel supports connectors for pulling external context into
your workbook, and Skills for applying reusable task recipes. See
[Connectors and Skills](/docs/office-agents/connectors-and-skills) for
details.

## Set persistent instructions

Open Settings in the add-in sidebar and use the Instructions field to
set preferences that
apply to every conversation in Excel. Instructions are useful for
formatting conventions such as "format numbers with thousand separators"
or "always bold column headers", currency or locale preferences, or
recurring context about your workflow.

Instructions you set in Excel only apply to Excel. They are separate
from Instructions you set in PowerPoint or Word.

## Work across M365 apps

Claude for Excel shares context with Claude for PowerPoint, Word, and
Outlook, so a single conversation can span your open workbook,
presentation, document, and inbox. See
[Work across M365 apps](/docs/office-agents/work-across-apps).

## Context and session management

The add-in handles long sessions and protects against accidental
overwrites for you.

* **Auto-compaction**: longer conversations are automatically compacted
  into new conversations to avoid running out of context. See
  [Understanding usage and length limits](https://support.claude.com/en/articles/11647753-understanding-usage-and-length-limits).
* **Overwrite protection**: Claude warns you before overwriting existing
  data to avoid accidental data loss.

Your use of Claude for Excel is associated with your existing Claude
account and is subject to the same usage limits.

## Models available

Claude for M365 offers a curated subset of the Claude models: the ones
that work best for Office tasks, so the list you see in the add-in can
be shorter than what you see in Claude.ai. Your organization's model
access settings also apply, and a model appears here only if your role
permits it. See
[Manage model access for your organization](https://support.claude.com/en/articles/15694740-manage-model-access-for-your-organization)
for how those settings interact with each product. If you connect
through Amazon Bedrock, Google Cloud Vertex AI, Microsoft Foundry, or an
LLM gateway, the available models come from that platform and your
admin's configuration instead of your Claude.ai model access settings.
See [Use Claude for M365 with third-party platforms](/docs/office-agents/third-party-platforms)
for details.

## Data handling

Inputs and outputs are deleted on the backend within 30 days of receipt
or generation, except in cases outlined in
[How long do you store my organization's data?](https://privacy.claude.com/en/articles/7996866-how-long-do-you-store-my-organization-s-data).
Data is cached for a number of hours after deletion so users can access
context in recently closed workbooks.

Chat history is stored locally in your browser using IndexedDB. It is
not synced across devices and can be cleared from Settings at any time.
Reinstalling the add-in or switching between Claude add-ins does not
remove it. When you open the Claude pane in a workbook you have used it
in before, it reopens your most recent conversation in that workbook and
shows a notice saying so; select New chat to start a fresh one. In a copy
of the workbook, or the same workbook under another name or folder, the pane
offers that conversation instead; select Continue to reopen it. See
[Data storage and retention](/docs/office-agents/data-storage) for where it
sits on disk and how long it is kept.

When you sign in with a Claude account and connect directly to
Anthropic, the add-in sends your
conversations to Anthropic, including the content Claude reads from your
workbook and any files you attach. Clearing chat history removes only
the copy in your browser. It does not delete the messages or attached
files that Anthropic keeps.

Claude for Excel does not inherit custom data retention settings your
organization might have set. Activity is not included in Enterprise
audit logs. Enterprise audit logs and the Compliance API are separate
features. For Enterprise organizations with the
[Compliance API](https://platform.claude.com/docs/en/manage-claude/compliance-api)
enabled, Claude for Excel sessions are included in the Compliance API.
This coverage requires no additional setup: the same Compliance Access
Keys apply.

## Sensitivity labels

Your organization can block Microsoft Purview sensitivity labels in Claude.
This feature is available on Enterprise plans. With blocking on, Claude does
not work with a workbook that has a blocked label, and does not upload an
attached file that has one. If Claude cannot read a workbook's label, it
does not work with the workbook either. See
[Block documents and email by sensitivity label](/docs/office-agents/sensitivity-labels).

## Current limitations

Claude for Excel is not recommended for:

* Final client deliverables without human review.
* Audit-critical calculations without verification.
* Models containing highly sensitive or regulated data without proper
  controls.

Unsupported capabilities:

* Data tables.
* Macros and VBA operations.

### Unsupported versions

The add-in does not run on these Excel versions.

* Excel 2016 and 2019 perpetual or volume license.
* Excel on iPad. The add-in requires SharedRuntime support, which iPad
  does not provide.
* Excel on Android.
* Older builds of Microsoft 365 Excel below the SharedRuntime threshold.

## Prompt injection risk

> [!WARNING]
>
> Only use Claude for Excel with trusted spreadsheets. Files from external
> sources can contain hidden instructions that manipulate the add-in into
> extracting data, modifying records, or performing destructive actions.

External files such as downloaded templates, vendor files, and data
imports can contain prompt injections that try to trick Claude into
taking unintended actions. Testing has identified scenarios where Claude for
Excel can be manipulated to extract sensitive information, modify
critical data, or perform destructive actions if allowed to act without
verification.

When Claude proposes a risky operation, you are asked to confirm before
it runs. Review confirmations carefully, especially for files from
external sources.

## Best practices

Follow these guidelines to use Claude for Excel safely and effectively.

* Always review changes before finalizing your work.
* Start with a trusted copy of the workbook before asking Claude to edit
  widely.
* Be specific about what you want changed.
* Verify that outputs match your organization's standards and your own
  judgment.