# Install financial services plugins for Cowork
Source: https://claude.com/docs/office-agents/fsi-plugins

Add the open-source financial services plugin set to Cowork for workflows such as financial modeling, equity research, investment banking, and private equity.

A set of open-source plugins extends Cowork with specialized
capabilities for financial services workflows, including financial
modeling, equity research, investment banking, and private equity.
The plugins also work in Claude Code.

The plugins live in a
[public GitHub repository](https://github.com/anthropics/financial-services)
that you can add as a marketplace in Cowork.

## What's included

The repository contains a core plugin and several add-on plugins that
build on it.

| Plugin | What it does |
| - | - |
| Financial analysis (core) | Build comparable company analyses, DCF models, LBO models, and 3-statement financials. Includes all shared MCP connectors for financial data providers. Install this first. |
| Investment banking | Draft CIMs, teasers, and process letters. Build buyer lists, run merger models, and create strip profiles. |
| Equity research | Write earnings updates and initiating coverage reports. Track catalysts and screen for new ideas. |
| Private equity | Source and screen deals, run due diligence checklists, draft IC memos, and monitor portfolio company KPIs. |

The repository also includes partner-built plugins from LSEG and S\&P
Global, which bring their financial data and analytics directly into
Cowork.

## Add the marketplace

**1. Open Cowork**

Open the Claude Desktop app and select the Cowork tab in the mode
selector.

**2. Open plugin browser**

Select "Customize" on the left sidebar, then "Browse plugins".

**3. Add the marketplace**

Select "Personal", click the "+" button, then select "Add
marketplace from GitHub". Enter the repository URL:
`https://github.com/anthropics/financial-services`

Once added, you'll see the available financial services plugins in your
marketplace.

## Install plugins

**1. Browse the marketplace**

From your plugin marketplace, browse the available financial
services plugins.

**2. Install the core first**

Install the financial analysis plugin first. It provides shared
tools and data connectors that the other plugins use.

**3. Install workflow add-ons**

Install any additional plugins that match your workflow needs.

Once installed, plugins activate automatically. Skills are applied when
relevant, or you can invoke them manually during your Cowork session by
typing `/` or clicking the "+" button.

## Available Skills

After installation, you can invoke Skills like the following.

> [!WARNING]
>
> AI-generated financial analysis should always be reviewed by a
> qualified professional before being used in decision-making.

| Skill | What it does |
| - | - |
| `/comps [company]` | Run a comparable company analysis. |
| `/dcf [company]` | Build a DCF valuation model. |
| `/earnings [company] [quarter]` | Generate a post-earnings update report. |
| `/one-pager [company]` | Create a one-page company profile. |
| `/ic-memo [project name]` | Draft an investment committee memo. |
| `/source [criteria]` | Source deals based on criteria. |

## MCP connectors

The financial analysis core plugin includes connectors for third-party
financial data providers including Daloopa, Morningstar, S\&P Global,
FactSet, Moody's, MT Newswires, Aiera, LSEG, PitchBook, Chronograph, and
Egnyte.

> [!NOTE]
>
> Access to these connectors may require a separate subscription or API
> key from the respective provider. Contact your data provider for
> details.

## Customize plugins for your firm

These plugins are starting points. Plugins are file-based Markdown and
JSON, so no code or infrastructure is required to customize them. Edit
the plugin files directly to match your firm's workflows.

* Add your firm's terminology, processes, and formatting standards to
  skill files.
* Swap or add MCP connectors to point at your specific data providers.
* Adjust workflow instructions to reflect how your team does analysis.
* Use `/ppt-template` to teach Claude your firm's branded PowerPoint
  layouts.

## Learn more

See the [Cowork and plugins for finance](https://claude.com/blog/cowork-plugins-finance)
blog post for background on how the plugins were designed.