# Configure a custom OpenTelemetry collector
Source: https://claude.com/docs/office-agents/opentelemetry

Route the Claude for M365 audit trail, including prompts, tool inputs and outputs, and document references, to an OpenTelemetry collector you operate.

Route audit telemetry from Claude for Excel, PowerPoint, Word,
and Outlook to your own OpenTelemetry (OTEL) collector. This gives you
control over retention and encryption and lets you feed the data into a
SIEM or observability platform.

This capability is available to Claude Enterprise organizations and to
direct-provider deployments on Amazon Bedrock, Google Cloud Vertex AI,
Microsoft Foundry, or an LLM gateway.

## What the collector receives

When a custom collector is configured, the add-in sends trace data for
every user turn. Each turn produces a tree of spans covering the prompt,
model calls, tool executions, and context compaction. Each uploaded file
has a span of its own, outside that tree.

Each span is sent when it ends. The prompt is on the turn's root span,
`agent.query`, which ends when the turn ends: when Claude finishes, the
user presses Stop, an error ends the turn, or the user starts a new chat.
A prompt therefore reaches the collector at the end of its turn.

If the task pane closes or reloads before then, the add-in ends the
turn's open spans with an error status and sends them, the prompt's span
first. Delivery is best effort:

* Some Office apps close the task pane without notifying the add-in.
  Nothing is sent then.
* Browsers limit the requests sent as a task pane closes to 64 KB in
  total. A span or log record that does not fit is not sent. A prompt
  can pass that limit by itself if you raise the
  [attribute size cap](#attribute-size-cap).
* The `agent.subagent_stream` span of a model call that a tool makes and
  the `file.upload` span of an upload in progress are not ended, so they
  are not sent.

For the setups described under [Set up the collector](#set-up-the-collector),
all span attributes are included. They carry user-generated content:
prompt text, tool inputs and outputs, and document URLs. The allowlist
filter that strips sensitive attributes on the Anthropic path does not
run on this path. On spans, tool names are still normalized: MCP
connector tool names are recorded as the literal `mcp_tool` rather than the
connector-specific name, and any other name that is not one of the
add-in's own tools is recorded as `unknown_tool`. For these setups,
assistant response text is not included. Your organization owns the
collected data; treat the endpoint as containing prompt, document,
mailbox, and calendar content when you scope access controls and
retention.

When the collector is instead delivered by an administrator-managed
settings document, such as the one Claude for Government delivers, the
add-in follows that document: it includes only the content categories
the administrator selected, sends log records for prompts, model calls,
and tool calls to `{your_url}/v1/logs`, and sends the spans only while
the administrator has turned traces on.

One of those categories is Claude's responses: when selected, the reply
is recorded as `response` on each model call's span and sent as its own
log record, `office_agent.assistant_response`. Each turn's spans and log
records also name the signed-in member as `user.email` and
`user.account_uuid`, and with a Claude for Government sign-in the
organization as `organization.id`, except a model call Claude makes while
running a tool, which is reported with the model and token counts only.

The add-in sends these log records to such a collector:

| Log record | Sent for |
| - | - |
| `office_agent.user_prompt` | Each prompt, when its turn ends |
| `office_agent.api_request` | Each model call that completes |
| `office_agent.api_error` | Each model call that is refused, fails, is cut off, or that the user stops |
| `office_agent.assistant_response` | Each completed model call whose reply contains text, when the Claude's responses category is selected |
| `office_agent.tool_result` | Each tool call that the add-in records as an `agent.tool_execution` span, whether or not traces are turned on |

Auxiliary model calls the add-in makes for itself, such as context
compaction (the `agent.compaction` span), the short progress headline
shown while Claude works, and connection checks, yield no log record.

Every record except `office_agent.assistant_response` carries
`event.name`, `duration_ms`, and the attributes of the span it reports,
as listed in the [span reference](#span-reference), minus tool output
and the reply text. `office_agent.assistant_response` carries
`event.name`, the reply as `response` and `response_chars`, `model`,
`request_id`, and the same surface, session, member, and organization
attributes as its model call.

In Claude for Outlook, tool inputs and outputs can hold mail and
calendar content, including the names, email addresses, and emails of
people other than the user.

Tool outputs can include:

* Emails, attachments, and calendar entries that Claude reads with a
  tool, with the names and email addresses of senders, recipients, and
  attendees.
* Other people's free and busy times, when Claude looks for a meeting
  time. If a person's calendar sharing lets the user see that person's
  meeting titles, the collector can receive those titles as well.

Tool inputs can include:

* The emails Claude drafts: the body, and any recipients and subject
  Claude sets.
* The meeting invitations Claude drafts, with their title, attendees,
  time, location, and body.
* Notes Claude saves to its scratchpad, which the add-in keeps on the
  user's device for later conversations. These notes can name other
  people and give their email addresses.

A tool input is recorded when the tool starts and sent when the tool's
span ends, so it reaches the collector even if the user then declines a
change the tool asks to make, or never sends the draft. If the pane
closes while the tool is still running, the add-in tries to send the
span, as [What the collector receives](#what-the-collector-receives)
describes. That span and its log record have no `tool.success`.

Without Microsoft Graph consent, the add-in's own tools read the email
or event the user has open. With
[Microsoft Graph consent](/docs/office-agents/outlook#grant-microsoft-graph-consent),
they can read mail and calendar entries from anywhere in the user's own
mailbox and calendar, and look up other people's free and busy times.

A collector delivered by an administrator-managed settings document
receives tool inputs only if the administrator selected the content
category for tool inputs. It receives tool outputs only if the
administrator selected the category for tool outputs and turned traces
on.

In every add-in, tool inputs include the words of a web search and the
full address of a web page that Claude fetches, when that call has a
tool span. The address includes any query string, and leaves out a user
name, a password, and the part after `#`. The values of the query
parameters `AWSAccessKeyId`, `Signature`, `sig`, `X-Goog-Signature`,
`X-Amz-Signature`, `X-Amz-Credential`, and `X-Amz-Security-Token`, in any
mix of upper and lower case, are replaced by `REDACTED`. The first four
are the ones that OpenTelemetry's URL convention lists. An address
carried as a parameter's value, as in a link that a mail filter has
rewritten, is treated the same way, one level deep. Every other
parameter, other tokens and keys included, is recorded as written. Text
that is not an `http` or `https` address is not recorded. The
[span reference](#span-reference) lists the calls that have no tool
span. Web search runs with a Claude account sign-in and on the
third-party platform connections that
[Differences from signing in with a Claude account](/docs/office-agents/third-party-platforms#differences-from-signing-in-with-a-claude-account)
lists. Web fetch runs only with a Claude account sign-in.

The tool output of a web search holds the number of results and the
API's error code, or `ok`. The tool output of a web fetch holds that
code, the host of the address, and the length of the page's data in
characters, which for a PDF is the length of its base64 text. Neither
holds the search results or the page's text.

Code that Claude runs with the code execution tool is recorded as that
tool's input, and what the code prints as that tool's output, each up to
the attribute size cap. An address that the code fetches can appear in
either, and the fetch can have a tool span of its own.

Metrics are not sent to custom collectors. The `office_agent.*` counter
namespace routes to Anthropic only. Token usage is the only counter that
also appears in the spans, as the `office_agent.token.usage` event
described under [Span events](#span-events).

Telemetry is sent over OTLP/HTTP to `{your_url}/v1/traces`, and the log
records above to `{your_url}/v1/logs`. gRPC is not supported because of
Office WebView constraints.

Every custom collector, however it is configured, also receives the
add-in's own diagnostic log records at `{your_url}/v1/logs`. This
includes a collector whose settings document turns traces off. Unlike
the records in the table above, these carry no `event.name`.

The add-in sends a record when it logs a warning or an error.

The body of a record is a fixed message from the add-in's code. It is
not text from the conversation, the document, or an error message. For
example, a tool call that fails in the main conversation sends a record
whose body is `tool_execution_failed`.

The records are not a count of failures:

* A tool call that fails in a way the add-in expects, such as a change
  the user declined or a tool a policy blocked, sends no
  `tool_execution_failed` record. Some policy refusals send a record of
  their own.
* When a script that Claude wrote for `execute_office_js` throws an
  error or Office rejects one of its calls, the add-in sends a record
  for about one in a hundred of those failures.
* A script that times out or that the add-in refuses to run sends a
  record each time.
* A PowerPoint slide worker's failed tool call sends no
  `tool_execution_failed` record.

A record can carry these attributes, in addition to the
[resource attributes](#resource-attributes).

| Attribute | Description |
| - | - |
| `component` | Part of the add-in that logged the record |
| `tool_name` | Tool the record is about, when there is one. Unlike on spans, a connector tool appears as `mcp__<server>__<tool>`, not as `mcp_tool` |
| `error_type`, `tool_error_type` | The add-in's error category and, for a tool, its failure class |
| `exception.type` | The error's name, usually its class name |
| `error_code` | Error code from Office or from the failed request, when there is one |
| `http_status` | Status of a failed HTTP request, when there is one |
| `stack_frames` | Up to three stack frames, each a function name, a script file or URL, and a line number, without the error message. By default the add-in cuts each URL down to its scheme, host, port, and path |
| `code_position`, `code_positions`, `react.component_positions` | On a `pane_crash` record, where in the add-in's own script files an uncaught error happened, each as a file name, line, and column. [Data storage](/docs/office-agents/data-storage) says when the add-in sends crash log records |
| `ms_since_page_load`, `script_sandbox_locked_down`, `top_level_commits_in_task`, `react.component_stack_state` | On a `pane_crash` record for the add-in's error page, numbers and fixed values that describe the add-in's state |
| `reason`, `outcome`, `kind`, `attempts`, `count`, `cap` | Values that add detail to some messages, usually a fixed code or a count. A few hold a short phrase from the add-in's code. The `reason` of a settings document the add-in could not read can quote a value from that document |
| `session_id` | Same value as `session.id` on spans |
| `surface`, `vendor` | Same values as `agent.surface` and `agent.vendor` on spans |
| `office.platform`, `office.host_detail` | The Office platform and, in Outlook, the Outlook client, when the add-in recorded them |

A collector delivered by an administrator-managed settings document that
does not select tool inputs, the `toolDetails` category, receives these
records in a reduced form. The add-in replaces the server and tool parts
of each connector tool name with hashes, so one tool always has the same
value, and adds a `body.length` attribute that holds the length of the
message.

## Endpoint requirements

The add-in exports telemetry from each user's browser: the taskpane at
`https://pivot.claude.ai` posts directly to your collector, so every
export is a cross-origin request. The endpoint must:

* Answer the `OPTIONS` preflight with `Access-Control-Allow-Origin`
  covering `https://pivot.claude.ai` and `Access-Control-Allow-Headers`
  covering `Content-Type` plus any headers you configure, such as
  `Authorization`.
* Return the same `Access-Control-Allow-Origin` header on the `POST`
  response.

Managed OTLP ingest endpoints such as Grafana Cloud are built for
server-to-server export and generally do not answer browser CORS
preflights. Point the add-in at an OpenTelemetry Collector you run,
configure the `cors` block on its OTLP HTTP receiver, and have that
collector forward to your backend. The collector makes the authenticated
call to your backend, so no credential needs to appear in export headers
that reach every signed-in user's browser.

### Address format

Set `otlp_endpoint` to the collector's base URL: a full URL that starts
with `https://` and does not end in `/v1/traces`. The add-in appends
`/v1/traces` for spans and `/v1/logs` for log records.

Browsers block requests from the add-in to most `http://` addresses. Some
browsers allow the user's own machine, such as `localhost`, and others do
not.

Browsers can also refuse requests from the add-in, which is served from
the public internet, to a host whose address is in a private IP range,
such as `10.0.0.0/8`. A collector there may receive nothing, and the
add-in shows no message in the task pane. Confirm in the browser's
developer tools that exports arrive. If they do not, put the collector,
or a relay to it, at a public IP address. A firewall can still limit who
reaches it, and it should require the authentication header that you set
with `otlp_headers`.

The add-in refuses an address that has any of these faults:

* It is not a valid URL. A space in or just after the host name makes it
  invalid.
* It uses a scheme other than `https://` or `http://`. This happens when a host
  name and port leave out `https://`: the browser reads the host name as the
  scheme.
* It contains a user name or password. If your collector needs credentials,
  send them in `otlp_headers`.
* It leads to the add-in's own server. This happens when an address leaves out
  `https://`, or has a stray space after `https:`.

Once the add-in has loaded a refused address, and until a corrected address
takes effect:

* The add-in sends no traces or logs, to your collector or to Anthropic, and
  does not send the headers you configured.
* The metrics and usage events that the add-in sends to Anthropic, which
  [What leaves the device](/docs/office-agents/data-storage#what-leaves-the-device)
  describes, are not affected. They report that an address was refused,
  without the address.
* The task pane shows no message. The browser console of the task pane shows
  one warning that starts with `[claude] Telemetry collector not used`.

When a corrected address takes effect depends on where you set it:

| Where the address is set | When the correction takes effect |
| - | - |
| Claude admin console | The next time the add-in loads |
| Enterprise Admin Console | As [Change settings or turn off sign-in](/docs/office-agents/admin-console#change-settings-or-turn-off-sign-in) describes |
| Bootstrap endpoint response | When the add-in next loads, or at its next scheduled call to the endpoint, before the response expires |
| Manifest URL or Entra ID claim | For users who are already connected, after they log out and sign in again. Logging out deletes their saved Outlook conversations and writing style |

## Set up the collector

Configuration differs by how your users sign in.

### Claude Enterprise organizations

An organization administrator sets the collector endpoint in the
Claude admin console under Organization settings, Data and privacy,
Monitoring, Office Agents. Three settings are available:

| Setting | Description |
| - | - |
| `otlp_endpoint` | Base URL of your OTLP collector. The add-in appends `/v1/traces` |
| `otlp_protocol` | Required: `http/json` or `http/protobuf`. Unless Anthropic has turned on Protobuf export for your organization, the add-in sends OTLP/JSON with either choice |
| `otlp_headers` | Optional authentication headers in OpenTelemetry `key1=value1,key2=value2` format |

The add-in reads these settings when it loads and when a user signs in,
and waits up to 15 seconds for the answer. If a read fails, the add-in
tries up to three more times over the next two minutes. Only a collector
set in the Claude admin console is read this way.

Traces and diagnostic logs sent before an answer arrives go to
Anthropic's collector through the allowlist filter, which strips prompt
and tool content, and not to yours. If all four reads fail, traces and
diagnostic logs go the same way, and none to your collector, until a
later read succeeds, which is usually when the add-in next loads.

### Direct-provider deployments

Deployments that authenticate against Bedrock, Vertex AI, Foundry, or a
gateway supply these keys through the customer-configuration channels
described in
[Use Claude for M365 with third-party platforms](/docs/office-agents/third-party-platforms).

| Key | Format | Description |
| - | - | - |
| `otlp_endpoint` | HTTPS URL | Collector base URL. One trailing slash is stripped |
| `otlp_headers` | `key1=value1,key2=value2` | Optional authentication headers |
| `otlp_resource_attributes` | `key1=value1,key2=value2` | Optional attributes added to the resource of every span and log record. See [Label spans with resource attributes](#label-spans-with-resource-attributes) |

The `claude-for-msft-365-install` setup plugin writes these for you. To
set them by hand, use either channel below. A value in the bootstrap
response overrides the manifest parameter. If `entra_sso=1` is set and
the add-in signs in through your own Entra app registration, you can also
deliver these keys as ID token claims, as
[Per-user configuration](/docs/office-agents/third-party-platforms#per-user-configuration)
describes. Leave `otlp_headers` out of the claims when it holds a credential,
because
[other users can likely read extension attributes](/docs/office-agents/third-party-platforms#keep-credentials-out-of-extension-attributes).
Deliver it through a bootstrap endpoint instead.

**Manifest URL parameter.** Append the keys to the taskpane URL in your
custom manifest, with `otlp_headers` after `#` so the credential stays out of [server request logs](/docs/office-agents/third-party-platforms#keep-credentials-out-of-the-manifest-url-query-string).

```text theme={null}
https://pivot.claude.ai/?otlp_endpoint=https://otel-collector.example.com#otlp_headers=Authorization=Bearer%20<token>
```

**Bootstrap endpoint response.** Include the keys in the JSON body your
bootstrap endpoint returns.

```json theme={null}
{
  "otlp_endpoint": "https://otel-collector.example.com",
  "otlp_headers": "Authorization=Bearer <token>"
}
```

### Label spans with resource attributes

The `otlp_resource_attributes` configuration key adds attributes of your
choice to the OpenTelemetry resource of every span and log record the
add-in sends to your collector. Use it when your collector or tracing
backend routes or filters on resource attributes, or to record which
team or user a span belongs to.

Set the key through a manifest, ID token claims, or a bootstrap
endpoint, the channels that
[Per-user configuration](/docs/office-agents/third-party-platforms#per-user-configuration)
describes. The add-in ignores the key when users sign in with a Claude
account. It then takes its collector settings from the Claude admin
console or, for members who sign in through the
[Enterprise Admin Console](/docs/office-agents/admin-console), from that
console.

Write the value as one string of comma-separated `key=value` pairs. A
value cannot contain a comma, and the add-in ignores a pair with an empty
key or value. In a bootstrap response or an ID token claim, the add-in
uses each value as written and does not percent-decode it.

If one of your keys is one the add-in already sets, such as
`service.name`, your value replaces the add-in's.

The add-in adds your attributes only to the spans and log records it
sends to your collector. It does not add them to the metrics it sends to
Anthropic.

Use the manifest for a value shared by everyone. In the manifest URL,
percent-encode any space, `&`, `#`, `+`, or `%` in a value.

The browser sends a value after `?` to `pivot.claude.ai` each time the
add-in loads, as
[Keep credentials out of the manifest URL query string](/docs/office-agents/third-party-platforms#keep-credentials-out-of-the-manifest-url-query-string)
explains. Put the key after `#` if a value names a person or team.

The following taskpane URL adds the key to the URL already in a
manifest and labels every user's spans with an environment. It writes
`&` as `&amp;`, as the manifest XML requires.

```text theme={null}
https://pivot.claude.ai/?gateway=1&amp;m=excel3p-1.0.0.1&amp;otlp_endpoint=https://otel-collector.example.com&amp;otlp_resource_attributes=deployment.environment=prod
```

Use a bootstrap endpoint or a claim for a value that differs per user.
With `entra_sso=1`, the add-in sends the user's Microsoft Entra token
with each bootstrap request, so your endpoint can return a different
value for each user or team. With
[your own Entra app registration](/docs/office-agents/outlook#use-your-own-entra-app-instead),
an ID token claim can also carry a per-user value.

Unless members sign in through the Enterprise Admin Console, spans from
a direct-provider deployment carry no Claude user identity. A per-user
attribute is one way to attribute them to a user.

The following bootstrap response labels one user's spans with that
user's ID and team. The value must be a JSON string, not an object or an
array.

```json theme={null}
{
  "otlp_endpoint": "https://otel-collector.example.com",
  "otlp_resource_attributes": "enduser.id=alice@example.com,team.name=platform"
}
```

### Attribute size cap

Prompt, reply, tool-input, and tool-output attributes are truncated in
the add-in at 4,000 characters each by default and marked with a
trailing `…[truncated]`. Set the `otlp_attr_max_chars` configuration key to a
positive integer to change the cap. Values are clamped to between 256
and 32,000. Before raising the cap, confirm your collector and tracing
backend accept attribute values of the configured size: many backends
truncate or drop over-limit attributes at ingest, and a dropped span is
lost from the audit trail entirely.

## Deployment modes

The audit trail differs slightly depending on the sign-in path. With
either sign-in, each file a user attaches produces a `file.upload` span
whenever your collector receives spans, and `agent.query` carries the
MCP connection counts.

The add-in takes the MCP connection counts and the three `mcp.fetch_*`
attributes when it finishes loading the connectors of the user's Claude
account. The counts cover every MCP server that is connected or has
failed at that moment, including servers from your deployment's
configuration. On a third-party platform
connection, including one that your organization manages from the
Enterprise Admin Console, the add-in does not load a Claude account's
connectors, so the counts read 0 even while MCP servers from your
deployment's configuration are connected.

**Claude Enterprise (OAuth):** prompts, tool inputs and outputs, and
document URLs, plus user identity (`user.email`, `user.account_uuid`,
`organization.id`).

**Direct provider (Bedrock, Vertex AI, Foundry, gateway):** core audit
trail with prompts, tool inputs and outputs, and document URLs. No
Claude user identity unless members sign in through the Enterprise Admin
Console.
[Reconstruct a user session](#reconstruct-a-user-session) describes how
to attribute activity to a user.

## Span reference

Each user turn produces up to six span types. `agent.query` is the
root, and `agent.stream` and `agent.compaction` are its children.
`agent.tool_execution` is a child of `agent.stream`, or of `agent.query`
when the tool starts after its model call has ended. A PowerPoint slide
worker's tool call is a child of the `agent.tool_execution` span of its
`delegate_slides` call.
`agent.subagent_stream` is usually a child of the `agent.tool_execution`
span of the tool that made the request, which for a PowerPoint slide
worker is the `delegate_slides` span. `file.upload` arrives as a
separate root span.

`agent.query`, `agent.stream`, `agent.tool_execution`, and
`agent.compaction` each carry `agent.surface`, `agent.vendor`, and
`session.id`, so each can be filtered on its own. With a Claude account
or Claude for Government sign-in, they also carry `user.email`,
`user.bucket`, `user.account_uuid`, and `organization.id`.
`agent.subagent_stream` carries none of these. `file.upload`
carries `session.id` and, with one of those sign-ins, `user.email`;
correlate it to a turn by `session.id` and timestamp, since it has its
own trace ID.

The attribute tables use three marks:

* *content*: the attribute carries user-generated data.
* *Claude sign-in only*: the attribute is sent only when users sign in
  with a Claude account or a Claude for Government sign-in. Members who
  sign in through the Enterprise Admin Console also get `user.email`,
  `user.bucket`, and `user.account_uuid`, and no other attribute with
  this mark. Claude for Government sign-ins never get
  `org.rate_limit_tier`.
* *managed settings document only*: the attribute is sent only to a
  collector delivered by an administrator-managed settings document, and
  only when the administrator selected the attribute's category, as
  described under [What the collector receives](#what-the-collector-receives).

### Resource attributes

These are set on every span and log record. A deployment configured
through a manifest, ID token claims, or a bootstrap endpoint can add its
own with the
[`otlp_resource_attributes` key](#label-spans-with-resource-attributes).

| Attribute | Description |
| - | - |
| `service.name` | Fixed value `office-agent` |
| `service.version` | Fixed value `1.0.0`. Use `git.sha` to identify the build |
| `git.sha` | Build commit |

### agent.query

Root span, one per user turn, sent when the turn ends. SpanKind `INTERNAL`.

| Attribute | Description |
| - | - |
| `agent.surface` | `sheet`, `doc`, `slide`, or `mail` |
| `agent.vendor` | `m`, for Microsoft |
| `user.message` *content* | User prompt, truncated per the attribute cap |
| `user.message_chars` | Pre-truncation length of the prompt |
| `session.id` | Random identifier the add-in generates when the task pane loads. A new one replaces it when the chat is cleared, for example when the user starts a new chat, deletes all chats, or signs out. Opening an earlier chat from the history list keeps it, so one value can cover several chats |
| `document.url` *content* | URL of the open Office document |
| `agent.selected_model` | Model selected for the session |
| `office.platform` | `PC`, `Mac`, `OfficeOnline`, `iOS`, `Android`, or `Universal` |
| `office.version` | Office build number |
| `user.email` *Claude sign-in only* | User email |
| `user.bucket` *Claude sign-in only* | A whole number from 0 to 29 that the add-in computes from a SHA-256 hash of the user's email, for approximate counts of users. The same email address always gives the same number. Different users can share a number, and the email cannot be worked out from it |
| `user.account_uuid` *Claude sign-in only* | Claude account UUID |
| `organization.id` *Claude sign-in only* | Claude organization UUID |
| `org.rate_limit_tier` *Claude sign-in only* | Subscription tier |
| `org.type` *Claude sign-in only* | The plan type of the user's Claude organization, such as `claude_team` or `claude_enterprise`. With a Claude for Government sign-in, the fixed value `external_gateway` |
| `mcp.configured_count` | MCP servers connected or failed when the add-in finished loading the connectors of the user's Claude account, including servers from your deployment's configuration. 0 on a third-party platform connection, including one managed from the Enterprise Admin Console |
| `mcp.connected_count` | Of the servers in `mcp.configured_count`, those that were connected |
| `mcp.failed_count` | Of the servers in `mcp.configured_count`, those that had failed to connect |
| `mcp.fetch_status` | How the add-in's reading of the list of the user's Claude account connectors ended, in the load that `mcp.configured_count` describes: `success`, `error`, `timeout`, `no_auth`, or `not_attempted` |
| `mcp.fetch_duration_ms` | Time the add-in spent reading that list, in milliseconds. The add-in reads the list in pages of up to 100 connectors, so the time can cover several requests. About 0 when `mcp.fetch_status` is `no_auth`, since no request is sent. Absent when `mcp.fetch_status` is `not_attempted` |
| `mcp.fetch_http_status` | HTTP status of the last response the add-in received while reading that list. With `error` or `timeout` it can be 200, from an earlier page of the list or from a response the add-in could not read. Absent when `mcp.fetch_status` is `not_attempted` or `no_auth`, and when no response arrived |
| `file.upload.count` | Files attached to the turn |
| `file.upload.image_count` | Of those files, images: MIME type `image/*` |
| `file.upload.document_count` | Of those files, documents: `application/pdf`, `application/json`, `application/xml`, any `text/*` type, and any MIME type that contains `document`, `spreadsheet`, or `presentation`, such as those of .docx, .xlsx, and .pptx files. Any other type, such as `application/msword` or `application/vnd.ms-excel`, counts under `file.upload.other_count` |
| `file.upload.other_count` | Of those files, all others |
| `file.upload.total_bytes` | Total uploaded bytes |
| `error.name` | Exception class name, on failure |
| `agent.query_phase` | Phase at failure, on failure |
| `sandbox.function_freeze` | `on` or `off`: whether an extra protection for the scripts Claude runs was active in this task pane. `off` needs no action. Not set until the task pane has run its first script |

`mcp.fetch_status` takes one of five values:

* **success**: the add-in read the list.
* **error**: a request for the list was refused or failed.
* **timeout**: a response took more than 5 seconds.
* **no_auth**: the add-in had no Claude sign-in token to send.
* **not_attempted**: the load that `mcp.configured_count` describes had not
  finished by the end of the turn, or the add-in does not load the
  connectors of the user's Claude account, as on a third-party platform
  connection, including one managed from the Enterprise Admin Console.

### agent.stream

One span per model API call of the main conversation, child of
`agent.query`. SpanKind `CLIENT`. The model requests that tools make by
themselves, which the `agent.subagent_stream` section below lists, have
that span instead. Some others, such as the check of a memory before it
is saved, have no span.

| Attribute | Description |
| - | - |
| `model` | Model ID used |
| `max_tokens` | Maximum output tokens requested |
| `agent.message_count` | Messages in the conversation at stream start |
| `input_tokens` | Input tokens billed |
| `output_tokens` | Output tokens billed |
| `cache_read_tokens` | Tokens served from prompt cache |
| `cache_creation_tokens` | Tokens written to prompt cache |
| `stop_reason` | `end_turn`, `tool_use`, `max_tokens`, and similar |
| `request_id` | The `id` field of the message the provider returned for this call. It is not the `request-id` response header. Absent when the call fails |
| `response` *content, managed settings document only* | Text of Claude's reply (its text blocks), truncated per the attribute cap |
| `response_chars` *managed settings document only* | Full reply length in characters, sent with `response` |
| `error.name` | On failure, the exception class name (`APIUserAbortError` when the user stops the call; `Aborted` when the add-in abandons the call to retry it, because the conversation was reset, or because the task pane closed or reloaded) |

The add-in requests prompt caching on every call. Cache token attributes
are set from the provider's response and omitted when the provider does
not return them.

### agent.tool_execution

At most one span per tool call. Its parent is the `agent.stream` span of
the model call that requested the tool, or `agent.query` when the tool
starts after that model call has ended. A PowerPoint slide worker's call
has another parent, described below. SpanKind `INTERNAL`. This is the
primary record of what the model did to the document.

In Claude for PowerPoint, with a Claude account sign-in, Claude can build
several slides at once with `delegate_slides`. Each tool call that the
add-in runs or refuses for a slide worker has a span of this type too.
Its parent is the span of the `delegate_slides` call. It carries no
`tool.accept_decision`: a worker's call never asks for approval, and the
one decision that covers the workers' edits is recorded on the
`delegate_slides` span. When the call succeeds, its `tool.output` holds
the text that the worker received, without pictures. Its duration
includes any wait behind the worker's earlier edits and checks of the
same slide, and it has no `tool_run` event.

A call that the add-in refuses because it names another slide carries
`tool.error_type` `blocked`, and one that names a tool outside the
worker's set carries `unknown_tool`. A call that the add-in drops without
running has no span: one in a reply that is cut off at its length limit,
that arrives after the worker's last look at its slide, after Stop, or
after the worker's time limit, or that also holds a tool that the model
provider runs.

Other tool calls have no span of this type either. They show only as the
`agent.subagent_stream` spans of the model requests that made them. A
slide worker that starts a web search, a web fetch, a tool search, or
code execution is stopped when the reply that holds that call arrives,
and the call has no span. A web search that the check behind Word's
`explain_edits` tool runs has no span either.

| Attribute | Description |
| - | - |
| `tool_name` | Tool identifier, for example `get_cell_ranges` or `execute_office_js`. MCP connector tools are recorded as `mcp_tool`. Any other name that is not one of the add-in's own tools is recorded as `unknown_tool` |
| `tool.id` | Unique invocation ID |
| `tool.caller` | `direct` for tools the add-in runs, or `server_tool` for tools the model provider runs |
| `tool.owner` | `first_party` for built-in tools, or `third_party` for MCP connector tools |
| `tool.read_write` | `read` or `write`. For `execute_office_js` and the other tools listed under `deferred` below, the value follows the permission mode and not what the tool does: `write` in "Ask before edits" and "Accept all edits" mode, `read` in "Skip all permissions" mode |
| `tool.accept_decision` | Whether the add-in required the user's approval before it started the tool: `manual`, `auto_accept`, or `deferred`. Not set when `tool.caller` is `server_tool`, or on a PowerPoint slide worker's call |
| `tool.input` *content* | Serialized tool input, truncated per the attribute cap. For `web_search` and `tool_search_tool_bm25`, the `query`. For `web_fetch`, the `url_host` and the full `url`, including any query string, without a user name, a password, or the part after `#`, and with the values of the seven query parameters that [What the collector receives](#what-the-collector-receives) names replaced by `REDACTED`. For text that is not an `http` or `https` address, no `url` and the `url_host` `unknown`. Web fetch and tool search run only with a Claude account sign-in |
| `tool.success` | Boolean |
| `tool.output` *content* | Serialized tool output, truncated per the attribute cap. For `web_search`, the number of results and the API's error code, or `ok`. For `web_fetch`, that code, the host, and the length of the page's data in characters, which for a PDF is the length of its base64 text. For `tool_search_tool_bm25`, the number of results |
| `tool.output_chars` | Full output length in characters |
| `tool.error_type` | Error classification, on failure |
| `tool.office_error_code` | Error code from Microsoft's Office.js API, set mainly on failed `execute_office_js` calls, for example `PropertyNotLoaded` or `InvalidArgument`. The add-in records a code it does not recognize as `other`. Absent when the error has no such code, such as a JavaScript error in the script. `blob_not_found` is the add-in's own code, for a script that tried to attach an image but had none |
| `tool.office_error_location` | `chart` if Office.js reports that a failed call's error came from a chart object, otherwise `other`. Absent when Office.js reports no location |
| `sandbox.function_freeze` | `on` or `off`: whether an extra protection for the scripts Claude runs was active in this task pane. `off` needs no action. Not set until the task pane has run its first script |
| `tool.script_mentions_charts` | Boolean. Whether the script of an `execute_office_js` call contains `.charts`, the Office.js property that holds a worksheet's charts. Set when the span starts, so some calls that the user declines carry it too. Sheet surface only |

The add-in sets `tool.accept_decision` when the tool starts. The value
records whether the add-in required the user's approval at that moment.
It does not record whether an approval card was shown, before or during
the run, or what the user answered.

* **manual**: the add-in required the user's approval before the tool
  ran. If the user declined, or pressed Stop before answering, the span
  carries `tool.success` `false` and `tool.error_type` `user_rejected`.
* **auto_accept**: the add-in required no approval when the tool started.
  This is the value for most tools that only read, for most built-in
  edit tools while the permission mode is "Accept all edits" or "Skip
  all permissions", and for a connector tool after the user chose to
  always allow that connector's tools.
* **deferred**: the add-in required no approval when the tool started,
  and the tool is one of six that the add-in does not hold for approval
  before they start: `execute_office_js`, which runs a script Claude
  wrote, `store_blob`, and Outlook's `present_draft_email`,
  `present_draft_event`, `set_appointment_recurrence`, and
  `update_writing_style`.

Of the `deferred` tools, `execute_office_js` asks only if its script
reaches a step that needs approval, for example a change to the document
in "Ask before edits" mode or a mailbox search the user has not yet
allowed, so it can finish without showing an approval card.
`set_appointment_recurrence` and `update_writing_style` ask before they
write. The other three never ask. When the user declines an approval
card during the run, the call usually ends with `tool.success` `false`
and `tool.error_type` `user_rejected`.

The six tools are usually recorded as `deferred` in both "Ask before
edits" and "Accept all edits" mode, whether or not they change anything.
A script that only reads is `deferred` too. In "Skip all permissions"
mode they are usually recorded as `auto_accept`. They can still ask
there: `execute_office_js` before a mailbox search the user has not yet
allowed or a step the add-in treats as a security risk, and
`set_appointment_recurrence` and `update_writing_style` before they
write.

To see every script Claude ran, including the ones that changed the
document, filter on `tool_name` `execute_office_js`. A filter or alert
on `auto_accept` alone misses every script in the first two modes.

`auto_accept` tools can ask during the run too. Examples are
`update_instructions`, which changes the user's saved instructions, and
`update_setting`, which changes a setting such as web search. When the
user declines one of those changes, the span still carries
`tool.success` `true`, and `tool.output` holds the outcome.

### agent.subagent_stream

One span per model request that one of these makes by itself:

* the visual check of a slide or a document
* each request of a PowerPoint slide worker
* the check behind Word's `explain_edits` tool

Its parent is the `agent.tool_execution` span of the tool call that
started it. For a slide worker's requests and visual checks, that is the
`delegate_slides` span, not the span of the worker's own call. When
several tools are running and the add-in cannot tell which one made the
request, it is a root span with a trace ID of its own. SpanKind
`CLIENT`.

| Attribute | Description |
| - | - |
| `model` | Model ID used |
| `max_tokens` | Maximum output tokens requested |
| `input_tokens` | Input tokens billed |
| `output_tokens` | Output tokens billed |
| `cache_read_tokens` | Tokens served from prompt cache |
| `cache_creation_tokens` | Tokens written to prompt cache |
| `stop_reason` | As on `agent.stream` |
| `error.name` | Exception class name, on failure |

A request that completes carries `model`, `input_tokens`, and
`output_tokens`. Which of the other attributes it carries depends on the
tool.

### agent.compaction

One span per automatic conversation summarization when context nears
the window limit, child of `agent.query`. SpanKind `CLIENT`. Also
carries `office.platform` and `office.version` beside the identity
attributes the other `agent.*` spans carry.

| Attribute | Description |
| - | - |
| `compaction.pre_tokens` | Token count before summarization |
| `compaction.post_tokens` | Token count after summarization |
| `compaction.tokens_saved` | Delta |
| `compaction.success` | Boolean |
| `compaction.trigger` | `reactive` when the request was too long, `proactive` when the summary ran ahead of that |

### file.upload

One span per uploaded file, emitted as its own root span rather than
under `agent.query`. SpanKind `CLIENT`. Sent with either sign-in. Also
carries `session.id` and, with a Claude account or Claude for Government
sign-in, `user.email`. Correlate to the turn by `session.id` and
timestamp.

| Attribute | Description |
| - | - |
| `file.upload.size_bytes` | File size |
| `file.upload.mime_type` | MIME type |
| `file.upload.file_id` | Anthropic Files API identifier. When the file stays in the add-in instead, `local_` followed by a random UUID. Absent when the upload fails |
| `file.upload.success` | Boolean |

## Span events

Spans carry timestamped events for lifecycle transitions:

* `agent.query`: `exception`, `file_upload`
* `agent.stream`: `first_token`, `stream_complete`, `stream_error`
* `agent.tool_execution`: `tool_init`, `tool_run`, `tool_result`, `tool_error`
* `agent.subagent_stream`: `exception`, when a slide's visual check or a slide worker's request fails. A failed request of another kind shows only as `error.name` and an error status
* `agent.compaction`: `compaction_start`, `compaction_complete`, `compaction_error`
* `file.upload`: `exception`

Each `file_upload` event on `agent.query` describes one file attached to
the turn and carries three attributes:

| Attribute | Description |
| - | - |
| `file_id` | The same value as [`file.upload.file_id`](#file-upload) on that file's `file.upload` span |
| `mime_type` | The file's MIME type. It can differ from `file.upload.mime_type`, which records the type the browser reported before the upload |
| `content_category` | `image`, `document`, or `other`, by the same rules as `file.upload.image_count`, `file.upload.document_count`, and `file.upload.other_count` |

Every collector that receives spans gets these three attributes,
whichever [content categories](#what-the-collector-receives) it
receives.

One counter also appears as a span event. `office_agent.token.usage` is
emitted on each `agent.stream` span whose call completes, once for each
token type with a nonzero count, with `token_usage.type` (`input`,
`output`, `cacheRead`, or `cacheCreation`), `token_usage.model`, and
`token_usage.token_count`. A collector that receives only some content
categories gets this event without its attributes. The same counts are
on the `agent.stream` span as `input_tokens`, `output_tokens`,
`cache_read_tokens`, and `cache_creation_tokens`.

The add-in's other counters, such as the Excel cell-edit collision count
and the Word document-edit counts, are not sent to custom collectors and do
not appear on spans.

## Reconstruct a user session

The span tree produces an ordered record of each turn's prompt and of
the tool calls that have `agent.tool_execution` spans, in both
deployment modes. When closing or reloading the pane cuts a turn off,
its `agent.query` span usually still arrives, with an error status. If it
does not, as [What the collector receives](#what-the-collector-receives)
explains, the prompt is missing and the turn's other spans name a parent
that never arrives. For the setups described under
[Set up the collector](#set-up-the-collector), it does not include the
text of Claude's replies. It also leaves out the clarifying questions
that Claude asks the user with answer choices, and the user's answers.

For Claude Enterprise deployments, filter `agent.query` spans by
`user.email` or `user.account_uuid` and `session.id`, order them by
timestamp, and read `user.message` and `document.url` for each turn.
Then follow each `agent.query` span's trace ID to its
`agent.tool_execution` descendants, ordered by timestamp, to see what
was attempted (`tool.input`), the result (`tool.output`), and whether
the add-in required the user's approval before the tool started
(`tool.accept_decision`).

For direct-provider deployments, filter `agent.query` spans by
`session.id` to isolate one session, and use `document.url` to identify
the file. Per-turn reconstruction then follows the same trace-ID walk.

Where users sign in with neither a Claude account nor a Claude for
Government sign-in, the spans do not name the user. The add-in does not
send `session.id` to your model provider,
gateway, bootstrap endpoint, or identity provider, so their logs cannot
be joined on it. The chat's model requests carry a different
identifier: the `session_id` key inside `metadata.user_id` holds an ID
the add-in keeps for each saved chat, which does not match
`session.id`.

To attribute a session to a user, take `request_id` from one of its
completed `agent.stream` spans and look for the same message `id` in the
logs of the service the add-in calls: your gateway, or your cloud
provider when the add-in connects to it directly. The response is
streamed, and the `id` arrives near the start of the stream, in the
`message_start` event. This works only if those logs record that `id`
and identify each user, which a gateway token shared by all users does
not do by itself.