# Use Claude for Outlook
Source: https://claude.com/docs/office-agents/outlook

An Outlook add-in that integrates Claude into your inbox and calendar, for Pro, Max, Team, and Enterprise plans.

> [!WARNING]
>
> After the September and October 2026 Microsoft 365 updates on Windows, some
> users are missing their chat history and uploaded skills in the Claude add-in.
> Anthropic is working with Microsoft to solve this issue. In the meantime, see
> [what you and your IT team can do](/docs/office-agents/data-storage#chat-history-and-skills-missing-after-a-microsoft-365-update-on-windows).

Claude for Outlook is an add-in that brings Claude into your Outlook inbox
and calendar. It is built for professionals whose work runs through email,
including private equity and investment banking associates managing deal
flow, in-house legal teams running counterparty negotiations, and
consultants tracking multiple client threads.

> [!NOTE]
>
> Claude for Outlook is generally available to Pro, Max, Team,
> and Enterprise plans.
> It is not available on the Free plan. Claude for Outlook is also generally
> available if you connect through a
> [third-party platform](/docs/office-agents/third-party-platforms), where you can
> use the add-in without a Claude account.

## What you can do

With Claude for Outlook, you can:

* Triage your unread inbox into what needs you, what Claude can handle,
  and what is noise.
* Draft replies, reply-alls, and forwards, in your voice if you let Claude
  learn it, landed unsent in Outlook's compose pane.
* Summarize long threads into decisions made, open items, and who owes
  what, with per-email citations.
* Read `.docx` and `.xlsx` attachments inline without opening them.
* Find meeting times across attendees and draft invites into Outlook's
  native appointment form.
* Prep for your next meeting with a one-page brief of recent threads and
  attached documents.

## Get started with Claude for Outlook

### Supported versions

Claude for Outlook runs on the following Outlook clients.

* Outlook on the web
* Outlook on Windows, both new Outlook and classic Outlook, with a
  Microsoft 365 subscription
* Outlook on Mac with a Microsoft 365 subscription

Claude for Outlook on Mac also needs macOS 13.3 or later. On earlier versions of
macOS, use Outlook on the web in a current browser.

In Outlook on the web with Chrome or Microsoft Edge at version 137 or
earlier, Claude may not be able to search your mailbox, read attachments, or
change a draft you have open. The same applies to Outlook on Windows when the
Microsoft Edge WebView2 Runtime, which Outlook uses to show add-ins, is at
version 137 or earlier. See
[Claude cannot search, read attachments, or change an open draft](#claude-cannot-search-read-attachments-or-change-an-open-draft).

The following are not supported: Outlook 2016 and 2019 perpetual or
volume-licensed editions, Outlook on iOS, Outlook on Android, and
mailboxes hosted on Exchange on-premises. Exchange Online through
Microsoft 365 is required.
Shared mailboxes and mailboxes you open as a delegate are also not
supported. Claude for Outlook searches, triages, and moves mail only in
your own mailbox.

Gmail, Yahoo, iCloud, IMAP, and POP accounts added to Outlook are not
supported. Microsoft states that Outlook on Windows does not support add-ins
on these accounts.

Anthropic has not tested Claude for Outlook with Outlook 2021 or 2024
perpetual or volume-licensed editions, including Office LTSC. Microsoft
ended support for Office 2021 and Office LTSC 2021 on October 13, 2026.

### Install for yourself

**1. Open the marketplace listing**

Go to the [Claude for Outlook listing on Microsoft AppSource](https://marketplace.microsoft.com/en-us/product/office/WA200010724?tab=Overview).

**2. Install the add-in**

Select "Get it now" to install.

**3. Open Claude in Outlook**

Open Outlook, then open or select an email. Select the Claude button
and sign in with your Claude account.

The add-in may not appear right away in desktop Outlook. If you do not see
the Claude button, restart Outlook.

The button is labeled Claude, and each Outlook client puts it in a
different place.

* **Outlook on the web and new Outlook on Windows**: open or select a
  message, select Apps on its action bar or More apps on the ribbon, then
  select Claude. To keep Claude on the ribbon and the action bar, select
  More apps on the ribbon, right-click Claude, and select Pin.
* **Classic Outlook on Windows**: set the Reading Pane to Right or Bottom
  in the View tab, because Microsoft states that add-ins are unavailable
  otherwise. Select a message, then select Claude on the Home tab of the
  ribbon. If Claude is not there, select All Apps on the ribbon, then
  select Claude. With the Simplified Ribbon, All Apps is behind the
  ellipsis button. If the message is open in its own window, look on the
  ribbon of that window.
* **Outlook on Mac**: set the Reading Pane to Right or Below in the View
  menu, because Microsoft states that add-ins are unavailable otherwise.
  Select a message, then select Claude on the toolbar. If Claude is not
  there, select the ellipsis button on the toolbar, then select Claude.

Your organization's Microsoft 365 administrator may need to let you install
store add-ins, or deploy Claude for Outlook for you. Features that
look beyond the open email, such as triage, search, and free/busy lookups,
also need a one-time approval to read your mailbox, which in some
organizations only an administrator can give. See
[Troubleshoot installation and setup](#troubleshoot-installation-and-setup).

### Keep Claude open when you switch emails

Pin the Claude pane before you send a request: select the pin icon at the top
of the pane. Pinning keeps the pane open as you move between emails, so Claude
can keep working. If the pane is not pinned, Outlook can close or reload it
when you select another email, and Claude stops.

The Pin command under More apps is different: it only keeps the Claude button
on the ribbon and the action bar.

[Microsoft states](https://learn.microsoft.com/en-us/office/dev/add-ins/outlook/pinnable-taskpane)
that pinning is available in Outlook on the web, new and classic Outlook on
Windows, and Outlook on Mac, but not in Outlook.com or for appointments and
meetings. If there is no pin, stay on the same email or event until Claude
finishes.

Even when the pane is pinned, Claude may act on the email you switch to while
it works. If your request is about one email, stay on that email until Claude
finishes, or check that the result is about the email you meant.

Some actions can still stop Claude:

* Pinning the pane while Claude is working.
* Opening a draft, such as a reply, forward, or new email. If Claude is not
  open beside the draft, select the Claude button there and pin the pane again.
* Switching folders.
* Selecting an email whose sensitivity label is
  [blocked or cannot be checked](/docs/office-agents/sensitivity-labels#outlook),
  if your organization blocks labels.

If Claude stops, it does not continue by itself. Your most recent chat usually
comes back when the pane opens again, but its last part may be missing. Check
what Claude already did, such as moving or flagging emails, then send your
request again.

### Remove the add-in

Where you remove Claude for Outlook depends on your Outlook client.

In Outlook on the web and Outlook on Windows, select More Apps on the
navigation bar or All Apps on the ribbon, then Add apps. On the Apps page,
select Manage your apps, find Claude, and select More options, then
Remove. Microsoft's
[Use add-ins in Outlook](https://support.microsoft.com/en-us/office/use-add-ins-in-outlook-1ee261f9-49bf-4ba6-b3e2-2ba7bcab64c8)
page gives these steps for new Outlook. In classic Outlook, the button after
All Apps is Add Apps or Get Add-ins, depending on your version or account
type. Get Add-ins opens the Add-Ins for Outlook dialog instead of the Apps
page, so remove Claude there.

In Outlook on Mac, open the
[Add-Ins for Outlook dialog](https://aka.ms/olksideload) in a browser and
remove Claude there.

If there is no option to remove it, your administrator manages the add-in.
Ask them to remove it.

### Deploy to your organization

Organization admins can deploy Claude for Outlook through the Microsoft
365 Admin Center.

**1. Open Integrated apps**

In the [Microsoft 365 Admin Center](https://admin.microsoft.com), go
to Settings, then Integrated apps.

**2. Find the add-in**

Search for "Claude for Outlook" in Microsoft AppSource.

**3. Deploy**

Deploy the add-in to your organization or to specific people. See
[Microsoft's deployment guide](https://learn.microsoft.com/en-us/microsoft-365/admin/manage/manage-deployment-of-add-ins)
for assignment options.

**4. Grant Microsoft Graph consent**

Complete the [Microsoft Graph admin consent](#grant-microsoft-graph-consent)
step below so users are not prompted individually.

> [!NOTE]
>
> If your organization uses Microsoft Entra Privileged Identity
> Management (PIM) for admin roles, the Integrated apps page does not
> recognize roles activated through PIM, so deployment fails. This is a
> [known Microsoft issue](https://learn.microsoft.com/en-us/office/dev/add-ins/resources/resources-office-add-in-known-issues),
> tracking ID 11126536. To work around it, deploy from an admin account
> with the required role assigned as permanently active rather than
> PIM-eligible. See
> [Microsoft's troubleshooting guidance](https://learn.microsoft.com/en-us/troubleshoot/microsoft-365/admin/miscellaneous/cannot-deploy-add-in-integrated-apps-menu).
> Individual users can still
> [install the add-in themselves](#install-for-yourself).

After installation, team members open Outlook, open any email, select the
Claude button, and sign in with their Claude credentials. See
[Install for yourself](#install-for-yourself) for where each Outlook client
puts the button, and
[Keep Claude open when you switch emails](#keep-claude-open-when-you-switch-emails)
for how to pin the pane.

You do not need to turn on the setting that lets users access the Office
Store, which Microsoft now calls Microsoft Marketplace, to deploy Claude for
Outlook.
[Microsoft states](https://learn.microsoft.com/en-us/microsoft-365/admin/manage/manage-addins-in-the-admin-center)
that the setting does not apply to Outlook add-ins. If the add-in does not
appear for people 72 hours after you deploy it from the store, deploy it
from the manifest file instead, as described in
[Install from a manifest file](#install-from-a-manifest-file).

People who install the add-in for themselves need the
[My Marketplace Apps user role](https://learn.microsoft.com/en-us/exchange/clients-and-mobile-in-exchange-online/add-ins-for-outlook/specify-who-can-install-and-manage-add-ins)
in Exchange Online. Microsoft enables that role for everyone by default, so
check whether your organization removed it.

### Install from a manifest file

If deploying from the store does not work for your organization, an IT
administrator can deploy the add-in by uploading its manifest file directly.

**1. Download the manifest**

Download the
[Claude for Outlook manifest](https://pivot.claude.ai/manifest-outlook.xml)
and save it to a secure location.

**2. Open Integrated apps**

In the [Microsoft 365 Admin Center](https://admin.microsoft.com), go
to Settings, then Integrated apps.

**3. Upload the add-in**

Select Upload custom apps, then Office Add-in. Choose the option to
upload a manifest file from your device, select the file you downloaded,
and upload it.

**4. Assign people**

Choose your deployment scope: the entire organization, specific
people, specific groups, or just yourself for testing.

**5. Deploy**

Review the settings and select Finish deployment. The add-in can take
up to 72 hours to appear for everyone, and people may need to restart
Outlook to see it.

**6. Grant Microsoft Graph consent**

Complete the [Microsoft Graph admin consent](#grant-microsoft-graph-consent)
step below.

### Troubleshoot installation and setup

Find your symptom below.

#### The Claude button is missing after you install

Open or select a message first, then look where your Outlook client puts
the button. [Install for yourself](#install-for-yourself) lists the place
for each client. The add-in may not appear right away in desktop Outlook,
so restart Outlook if you still do not see the button.

#### "Get it now" does nothing or returns to the same page

Add-ins are installed on a mailbox, not on a device. Sign in to the listing
page with the same Microsoft account that you use in Outlook, then select
"Get it now" again.

If the install still does not complete, your organization may restrict who
can install Outlook add-ins. In Exchange Online, the
[My Marketplace Apps user role](https://learn.microsoft.com/en-us/exchange/clients-and-mobile-in-exchange-online/add-ins-for-outlook/specify-who-can-install-and-manage-add-ins)
controls whether people can install add-ins from the store for themselves.
Ask your Microsoft 365 administrator to assign you that role or to
[deploy Claude for Outlook to your organization](#deploy-to-your-organization).

#### You use a Gmail, Yahoo, iCloud, IMAP, or POP account in Outlook

These accounts are not supported. Claude for Outlook needs a mailbox on
Exchange Online, as described in [Supported versions](#supported-versions).

#### You use a Free Claude account

Claude for Outlook is not available on the Free plan. You can install the
add-in, but you cannot finish signing in. After you select "Connect" on the
page that opens in your browser, it says which plans include the add-in and
links to the upgrade page. The Claude pane keeps showing your sign-in code
until it expires.

To use Claude for Outlook, upgrade your plan. Then sign in again from the
Claude pane: select "Start over" if the code expired, "Continue in browser" if
your code still shows, or "Log in". In new Outlook on Windows,
"Continue in browser" reads "Continue in a new window".

If you also belong to an organization on a Team or Enterprise plan, you do
not need to upgrade. On the page in your browser, select "Try a different
account", choose that organization, and select "Connect" again.

#### Mailbox features are unavailable

Features that look beyond the open email, such as triage, search, and
free/busy lookups, need a one-time approval to read your mailbox. If the
setup screen says "Your admin needs to approve access", select "Copy link
for your admin" and send the link to your Microsoft 365 administrator.
After they approve, select "I've been approved". See
[Grant Microsoft Graph consent](#grant-microsoft-graph-consent) for what
the administrator does.

If the setup screen says "Your admin needs to grant you access", your
organization requires each person to be assigned to Claude, and you are not
assigned yet. Select "Copy request for your admin" and send the text to your
Microsoft 365 administrator. After they assign you, select "I've been
assigned".

You do not have to wait for your administrator. Select "Continue without
mailbox access" to use Claude on the email you have open. The other features
stay off until your administrator acts.

If you already continued, select the warning button in the row with the +
button at the message box. It offers the same link or request for your
administrator, and Retry for after they act.

If the setup screen says "This Outlook client doesn't support Microsoft
Graph sign-in", approval will not help, because this Outlook client cannot
use triage, search, or free/busy lookups. Unless your organization requires a
sensitivity label check, reading and drafting on the open email still work,
so select "Continue without mailbox access" to keep going.
To use those features, update Outlook to a current Microsoft 365
subscription version, or use Outlook on the web.

If a screen titled "Can't check this email's label" says "This Outlook client
doesn't support Microsoft Graph sign-in", your organization requires a
sensitivity label check that this client cannot run. That screen has no
"Continue without mailbox access" option, and Try again will not help. To use
Claude on that email, update Outlook or use Outlook on the web.

If access is already approved and Claude also cannot read attachments or
change a draft you have open, see
[Claude cannot search, read attachments, or change an open draft](#claude-cannot-search-read-attachments-or-change-an-open-draft).

#### The setup screen says "Couldn't connect to Microsoft Graph"

This message can mean that access to your mailbox has not been approved
yet, or that sign-in failed for another reason. Select Retry, and complete
the Microsoft sign-in if a window opens. If the window says "Need admin
approval", your Microsoft 365 administrator needs to approve access for your
organization, as described in
[Grant Microsoft Graph consent](#grant-microsoft-graph-consent). If the
screen changes to "Your admin needs to approve access" or "Your admin needs
to grant you access", follow
[Mailbox features are unavailable](#mailbox-features-are-unavailable).

If it still fails, ask your Microsoft 365 administrator whether they have
completed [Microsoft Graph consent](#grant-microsoft-graph-consent). If the
screen shows "Copy error for support", send them the copied text. If it shows
"Copy link for your admin", send them the link. To use Claude in the meantime,
select "Continue without mailbox access". Triage, search, and free/busy lookups
stay off until the connection works.

#### The setup screen says "Connect your mailbox"

Claude uses your mailbox for search, triage, and calendar, and has not
connected to it yet. Select "Connect mailbox" and follow the steps from
Microsoft. If Microsoft says an admin must approve, select "Copy link for your
admin" and send the link to your Microsoft 365 administrator. See
[Grant Microsoft Graph consent](#grant-microsoft-graph-consent) for what the
administrator does.

To use Claude in the meantime, select "Continue without mailbox access".
Triage, search, and free/busy lookups stay off until the connection works.
To connect later, select the warning button in the row with the + button at
the message box. It offers "Connect" and "Copy link".

#### The Claude pane is blank or does not load

If the pane shows "Claude couldn't load Office's add-in library", your
network may be blocking `appsforoffice.microsoft.com`. Ask your IT
administrator to allow that address, then reopen the pane.

If the pane stays blank, check that your Outlook is one of the
[supported versions](#supported-versions). Outlook 2016 and 2019 perpetual
or volume-licensed editions can run add-ins in an older browser engine, and
the Claude pane may stay blank there. Update to a current Microsoft 365
subscription version of Outlook, or use Outlook on the web.

#### Claude stops when you select another email

Pin the Claude pane before you send a request. See
[Keep Claude open when you switch emails](#keep-claude-open-when-you-switch-emails).

#### Claude cannot search, read attachments, or change an open draft

If only features that look beyond the open email, such as triage, search,
and free/busy lookups, do not work, mailbox access may not be approved yet.
See [Mailbox features are unavailable](#mailbox-features-are-unavailable).

If Claude also cannot read attachments on the open email or change a draft
you have open, check the causes below.

* **An older version of Chrome or Microsoft Edge in Outlook on the web**:
  at version 137 or earlier, these features may not work. Update the browser
  to the latest version, then restart it. If you cannot update it, ask your
  IT administrator.
* **An older WebView2 Runtime in Outlook on Windows**: Outlook on Windows
  shows add-ins in the Microsoft Edge WebView2 Runtime, and at version 137
  or earlier these features may not work. The runtime updates itself by
  default, separately from Outlook and Microsoft 365 updates. If it is out
  of date, your organization may manage its updates. Ask your IT
  administrator to update it to the latest version, then restart Outlook.
  See
  [Microsoft's guidance on WebView2 and Microsoft 365 Apps](https://learn.microsoft.com/en-us/deployoffice/webview2-install).
* **A content blocker**: some content blockers, such as ad blockers, have
  the same effect, even in a current browser. Turn off the content blocker,
  then reload the page or restart Outlook, and try again.

#### Outlook shows "Claude is unavailable for this email" or "Can't check this email's label"

Your organization blocks sensitivity labels, and the email has a blocked
label or Claude could not check its label. See
[Block documents and email by sensitivity label](/docs/office-agents/sensitivity-labels).

#### Messages fail or the model menu is missing on a third-party platform

On a third-party platform, Outlook supports fewer models than Excel,
PowerPoint, and Word. See
[Outlook messages fail or the model menu is missing](/docs/office-agents/third-party-platforms#outlook-messages-fail-or-the-model-menu-is-missing).

### Grant Microsoft Graph consent

Claude for Outlook reads mail and calendar data through Microsoft Graph.
This needs a one-time grant for your whole tenant, separate from the
Integrated apps deployment. A Global Administrator or a Cloud Application
Administrator can give it.

If your organization blocks sensitivity labels, people see "Can't check this
email's label" on received email until consent is granted.

Have one of these administrators open the following admin consent link in a
browser where they are signed in to your Microsoft 365 tenant.

```
https://login.microsoftonline.com/organizations/v2.0/adminconsent?client_id=c2995f31-11e7-4882-b7a7-ef9def0a0266&scope=https://graph.microsoft.com/Mail.ReadWrite%20https://graph.microsoft.com/Calendars.Read%20https://graph.microsoft.com/User.Read%20offline_access&redirect_uri=https://pivot.claude.ai/auth/callback
```

The administrator sees a Microsoft permissions screen listing
`Mail.ReadWrite`, `Calendars.Read`, `User.Read`, and `offline_access`.
After they select Accept, all users in the organization
can use Claude for Outlook without additional Microsoft prompts. The grant
takes effect immediately. Only the add-in rollout itself can take up to 72
hours.

If this step is skipped, people may see "Connect your mailbox", "Your admin
needs to approve access", or "Couldn't connect to Microsoft Graph" on the
Claude setup screen.
If they try again from there, Microsoft may show its own "Need admin
approval" window.

The redirect to `pivot.claude.ai` after consent carries only the consent
outcome, never a token or authorization code. See
[Why sign-in redirects through pivot.claude.ai](/docs/office-agents/third-party-platforms#why-sign-in-redirects-through-pivot-claude-ai)
for what each redirect carries and how to verify it in a network capture.

#### Use your own Entra app instead

If your organization's policy does not permit consenting to a third-party
multi-tenant application, register a single-tenant application in the
Microsoft Entra admin center and have the add-in use it instead. The data
flow is identical; the Graph token stays in the user's Outlook client
either way. The difference is that approval and Conditional Access policy
live entirely under an application your organization owns.

**1. Register the application**

In the Entra admin center, go to App registrations and create a new
registration. Choose "Accounts in this organizational directory only".

**2. Configure authentication**

Under Authentication, add a Single-page application platform with
redirect URI `brk-multihub://pivot.claude.ai`. In Advanced settings,
set "Allow public client flows" to Yes.

**3. Add Graph permissions**

Under API permissions, add the Microsoft Graph delegated permissions
`Mail.ReadWrite`, `Calendars.Read`, `User.Read`, and `offline_access`.
Select "Grant admin consent" for your tenant.

**4. Add the client ID to the manifest**

Copy the application's client ID from the Overview page. Download the
manifest from the
[Install from a manifest file](#install-from-a-manifest-file) section
and open it in a text editor. Search for `https://pivot.claude.ai/?m=`.
At the end of every URL that starts this way, inside the quotation
marks, add `&amp;graph_client_id=YOUR_CLIENT_ID`. Lines that refer to a
URL by `resid` need no change, and neither do the icon or support
URLs. Save the file, then upload and deploy it as that section
describes.

The following example shows one edited line. The version number in your
file can differ. Type `&amp;` exactly as shown: an XML file cannot contain
`&` on its own.

```xml theme={null}
<bt:Url id="Taskpane.Url" DefaultValue="https://pivot.claude.ai/?m=outlook-1.0.0.5&amp;graph_client_id=YOUR_CLIENT_ID"/>
```

With this option, skip the admin consent link entirely. Users do not see a
Microsoft permissions prompt because your tenant has already consented to
your own application.

If you deploy through a third-party platform and generate your manifests
with the [setup wizard](/docs/office-agents/third-party-platforms#run-the-setup-wizard),
provide the client ID to the wizard as `graph_client_id` instead of
editing the file. See
[Deploy to Outlook](/docs/office-agents/third-party-platforms#deploy-to-outlook).

### Deploy in a US Government or national cloud

If your Microsoft 365 tenant is in GCC High, DoD, or 21Vianet, register
your own Entra application with `graph_client_id` as described above
(Anthropic's multi-tenant application exists only in the global cloud)
and set `graph_cloud` to the matching value:

| Tenant | `graph_cloud` |
| - | - |
| Commercial or GCC | `global` (default; may be omitted) |
| GCC High | `us-gov-high` |
| DoD | `us-gov-dod` |
| 21Vianet (China) | `china` |

For a DoD tenant, every URL in the manifest that starts with
`https://pivot.claude.ai/?m=` ends with:

```
&amp;graph_client_id=YOUR_CLIENT_ID&amp;graph_cloud=us-gov-dod
```

For GCC High and 21Vianet tenants, `graph_cloud` may be omitted: the
add-in detects those clouds at sign-in from the authority host Outlook
reports. Setting it explicitly is still recommended when your compliance
program requires the endpoints to be fixed in the reviewed manifest
rather than derived at runtime. DoD tenants share an authority host with
GCC High, so `graph_cloud=us-gov-dod` is always required for DoD.

### Stop Claude from deleting mail

As an administrator, you can stop Claude from deleting your users' mail.
Deleting is on by default. When you turn it off, the add-in refuses these
actions in every permission mode, and users cannot approve them:

* Moving an email, a draft, or a folder to Deleted Items or Junk Email, or
  to a folder inside either one.
* Deleting emails or drafts through the Microsoft 365 connector from inside
  the add-in.

Claude can still archive, file, flag, and draft mail. When a user asks Claude
to delete mail, Claude explains that an administrator has turned this off.
Users can still delete mail themselves in Outlook.

**1. Edit the manifest**

Open the manifest that you deploy, or download it as described in
[Install from a manifest file](#install-from-a-manifest-file). Search for
`https://pivot.claude.ai/?`. Add `&amp;disabled_features=mail.delete` to
the end of every URL that starts this way, or before the `#` if the URL
has one. If a URL already has `disabled_features`, add `mail.delete` to
that list instead, as in `disabled_features=thumbs,mail.delete`.

**2. Deploy the manifest**

If you deployed this manifest before, raise the number in its
`<Version>` element. Upload the file in the Microsoft 365 Admin Center.
The setting applies only to the add-in installed from this file, so
remove any deployment from the store, and
[turn off store installs](https://learn.microsoft.com/en-us/exchange/clients-and-mobile-in-exchange-online/add-ins-for-outlook/specify-who-can-install-and-manage-add-ins)
for your users.

**3. Check the setting**

After the update reaches Outlook, ask Claude to delete a test email.
Claude replies that an administrator has turned off deleting.

If a bootstrap endpoint or your own Entra claims also return
[`disabled_features`](/docs/office-agents/third-party-platforms#admin-feature-controls),
list `mail.delete` there too, since that list replaces the manifest's.

If you turn off any feature in the
[Enterprise Admin Console](/docs/office-agents/admin-console), the console's list
also replaces the manifest's. You can't set `mail.delete` in the console, so
Claude can then delete mail for members who sign in to your organization.

The setting does not cover the following:

* **The Microsoft 365 connector elsewhere**: Claude on the web, Claude
  Desktop, and any Claude for M365 add-in deployed without the setting can
  still delete mail through the connector. To prevent that, block the
  connector's `outlook_trash_thread`, `outlook_batch_delete_messages`, and
  `outlook_delete_draft` tools in your Claude organization's connector
  settings.
* **Other connectors**: their tools for deleting mail still work.
* **Retention policies**: Claude can file mail into a folder that your
  retention policy later empties.

### Connect through a third-party platform

If your organization routes API traffic through an internal LLM gateway,
Amazon Bedrock, Google Cloud Vertex AI, or Microsoft Foundry, you can use
the add-in without Claude accounts. This is the same gateway pattern used
by Claude Code.

For setup instructions and gateway requirements, see
[Use Claude for M365 with third-party platforms](/docs/office-agents/third-party-platforms).

## Triage your inbox

Ask Claude what needs your attention. Claude reads your unread mail and
attachments and sorts them into three groups: action items for you, items
Claude can handle for your review, and noise you can archive in one
selection. Each action item carries a one-line reason. Items Claude can
handle, such as short acknowledgments, come with an action Claude proposes,
and Claude drafts the replies when you say so.

Prompts to try:

* "What needs me?"
* "Draft replies for everything you can handle"
* "Archive all the calendar responses and newsletters"

## Draft replies in your voice

Tell Claude what you want to say. It drafts the reply into Outlook's
native compose pane, unsent. If you say yes when Claude asks during setup,
or select "Learn my writing style" under Writing style in Settings and
confirm, Claude reads your recent sent mail once and writes a style guide, so
the draft matches your sentence length and formality register. Claude does
not read your sent mail to write the guide at any other time. It can still
read sent messages for other tasks, such as drafting a reply. To update the
guide, select the button again, edit it in Settings, or tell Claude in chat how
drafts should sound. Claude shows you the change to the guide in a card and
saves it only if you allow it. Claude suggests such changes while "Let Claude
suggest improvements" is on under Instructions in Settings. To delete the style
guide, Claude's
scratchpad, and what Claude learned from your edits on this device, select
"Delete what Claude
has learned about my writing" under Writing style in Settings. Claude usually
ends a draft with your sign-off from the guide, or, with no guide or one that
doesn't say, a short closing and your first name, even if Outlook adds your
signature below it. If the guide says you don't sign off, Claude adds none. To
change how drafts end, tell Claude.
Claude chooses reply versus reply-all deliberately and warns before adding
anyone who was not on the thread.

Prompts to try:

* "Reply to this and agree to the extension, push back on the fee"
* "Reply-all thanking everyone and confirming Thursday works"
* "Forward this to Dana with a two-line summary"

## Summarize long threads

Claude reads the entire conversation, including every reply and forward,
and tells you what has been decided, what is still open, and who owes
what. Every claim cites the specific email it came from. Selecting a
citation opens that message in Outlook.

Prompts to try:

* "What's been decided and what's still open?"
* "Who owes what on this thread?"

## Read attachments inline

Claude reads `.docx` and `.xlsx` attachments on the open email without
you opening them. For `.pptx` attachments, open the deck in PowerPoint
with the thread loaded as context using
[Work across M365 apps](/docs/office-agents/work-across-apps). PDF attachments
are not currently read inline; save the file and upload it through the
sidebar instead.

Prompts to try:

* "Summarize the attached memo"
* "What's in the spreadsheet on this email?"

## Search your mailbox

Ask Claude to find a past conversation by topic. Claude searches your mailbox
by keyword, using words it picks from your request.
Results return as citations that open the source message in Outlook so
you can verify every answer against the original email.

Prompts to try:

* "When did we last discuss the cap with Fernwood?"
* "Find the email where Dana sent the revised term sheet"

## Find time and create events

Claude checks free/busy for everyone whose calendar you can see and
proposes slots that respect working hours and existing holds. The invite
is drafted into Outlook's native appointment form with attendees, subject,
and agenda for you to review and send.

To make a meeting repeat, open it for editing as the organizer and ask
Claude. This works on a new invite, a saved meeting, or a whole series.
Claude lists the pattern, dates, time, and time zone it will set and waits
for you to allow the change. Nothing is saved or sent until you click Save
or Send in Outlook. All-day events are not supported.

Prompts to try:

* "Find 30 minutes with Dana and the Fernwood team next week"
* "Block Thursday afternoon for deep work"
* "Make this weekly through the end of June"

## Prep for meetings

For your next event, Claude pulls the last thread with each attendee and
any attached documents into a one-page brief, so you walk in knowing the
open items and what each person last said.

Prompts to try:

* "Prep me for my 2pm"
* "What's open with Dana before our call?"

## Work across M365 apps

Claude for Outlook shares context with Claude for Excel, PowerPoint, and
Word, so Claude can work across your open Office apps in a single
conversation. For example, you can open an attached letter of intent in
Word with the email thread already loaded as context, or pull numbers from
an email into an open Excel model, without copying between apps.

For setup instructions, see
[Work across M365 apps](/docs/office-agents/work-across-apps).

## Model availability

When you sign in with a Claude account and connect directly to Anthropic, you
can choose from the models in the
model menu, which depend on your plan and your organization's settings. When
you connect through a
third-party platform such as Amazon Bedrock, Vertex AI, Microsoft Foundry,
or an LLM gateway, Claude for Outlook supports Claude Opus 4.7 and later
and Claude Sonnet 5 and later. Earlier model generations are not available
in Outlook on those platforms. If messages fail or the model menu is missing,
see
[troubleshooting for third-party platforms](/docs/office-agents/third-party-platforms#outlook-messages-fail-or-the-model-menu-is-missing).

## How Claude accesses your mailbox

Claude reads the email or event you have open via Office.js. For anything
that spans your mailbox or calendar, including thread retrieval, search,
free/busy lookups, and move or flag operations, Claude uses Microsoft
Graph. All Graph calls run in your browser, and the Graph access token
stays in the browser's MSAL cache and is never sent to Anthropic.

The add-in never sends mail or invites. It does not request
the `Mail.Send` permission. Every draft lands unsent in Outlook's compose
or appointment form, and you click Send.

![Claude reads the open item via Office.js and uses Microsoft Graph for mailbox-wide actions; the Graph token stays in the browser.](https://mintcdn.com/claude-ai/ipa6YoLZhjD3jbxx/images/office-agents/architecture/outlook-graph.png?fit=max\&auto=format\&n=ipa6YoLZhjD3jbxx\&q=85\&s=d155d2c0ee1bb10010167fdc5f1bd68e)

Outlook mailbox access: the open item comes through Office.js, broader mailbox actions use Microsoft Graph, and the Graph token stays in the browser.

Claude asks for your approval before it uses the add-in's own access to
search your email by keyword or date, or to list more than 25 emails from
your folders in a single step. A step is one piece of code that Claude runs,
and a request can take several steps.

Without asking, in each step Claude can list up to 25 emails from your
folders, such as the newest emails in a folder or the emails from one sender,
and can open emails it has already found. Over several steps, Claude can read
more than 25 emails in total without asking. It can also read the emails you
select in Outlook and the conversation you have open. These don't count
toward the 25.

To stop being asked on this device, select "Always allow mailbox search" on
the approval card, or turn on the "Always allow mailbox search" switch in
Settings. Selecting the button on the card turns on the same switch, so you
can check it or turn it off in Settings later.

While that switch is on, Claude also reads the subject, sender, date, and a
short preview of up to five emails in your mailbox that involve or mention
one person: the sender of the message you have open or, if you sent that
message, its first recipient other than you. Turn the switch off in Settings
to stop these lookups and to be asked again.

Connectors are separate from the add-in's own access. A
[connector](/docs/office-agents/connectors-and-skills), such as Microsoft 365,
can send mail, messages, or invites. Claude asks for your approval before
each connector action, unless you selected the "Always allow" button for that
connector, such as "Always allow Microsoft 365 tools", on its approval card.

The add-in saves the "Always allow mailbox search" switch, the "Always allow"
choices, and the permission mode on the device, not with your account. They
stay for the next person who uses the add-in there, even under a different
Claude account or Microsoft 365 account. Signing out does not clear them. To
keep these approvals from applying to the next person, take these steps before
someone else uses the device:

* Turn off the "Always allow mailbox search" switch in Settings. That clears
  mailbox search only.
* Select "Ask before edits" in the permission mode menu, in the row with the +
  button at the message box. If the menu is hidden, your
  [administrator's settings](/docs/office-agents/third-party-platforms#admin-feature-controls)
  keep Claude asking before edits, but a mode chosen earlier on the device
  stays saved. It applies again for anyone those settings don't cover, or
  after your administrator removes them. Deleting the add-in's data on the
  device clears it.
* Switch off each connector that you allowed. Select the + button at the
  message box, then "Connectors". The add-in then stops offering that
  connector's tools to Claude on this device, but it keeps the connector's
  "Always allow" choice. The add-in refuses any call that Claude still makes
  to that connector. The choice applies again when someone switches the
  connector back on.
* If you selected "Always allow on this device" on the card that asks to let
  Claude [work across your open Office apps](#work-across-m365-apps), turn off
  "Let Claude work across files" in Settings. Claude asks again after someone
  turns the setting back on.

No setting in the add-in clears a connector's "Always allow" choice. Deleting
the add-in's data on the device removes the choice, and a saved permission mode
with it, for example when you or an administrator clear the Office add-in cache
on Windows. That also deletes chat history, memory notes, uploaded skills,
connector registrations, and settings, for every Claude for M365 add-in that
uses the same storage. See
[Data retention](/docs/office-agents/data-storage#data-retention).

Some approval cards have no "Always allow" button, and Claude asks every
time:

* Some actions always need your approval, such as sending mail or Teams
  messages through the Microsoft 365 connector. The card says "This tool
  requires your approval each time it is used."
* If you
  [connect directly to Anthropic](#when-you-connect-directly-to-anthropic),
  your Claude organization's admins may have removed the button for every
  connector, for one connector, or for some of a connector's tools. The card
  says "Your organization requires approval each time this tool is used."
  Claude then asks even if you selected "Always allow" for that connector
  before.

When Claude searches mail through a connector, that connector's approval
applies, not the "Always allow mailbox search" switch.

On a third-party platform, the Microsoft 365 connector that Anthropic hosts
isn't supported. See
[Microsoft 365 connector](/docs/office-agents/third-party-platforms#microsoft-365-connector).

Where mailbox content goes after Claude reads it depends on how you
connect.

### When you connect directly to Anthropic

Mailbox content that Claude reads becomes part of the prompt sent to
`api.anthropic.com`. Standard API retention applies: see
[Data retention and audit](#data-retention-and-audit). The add-in does not
keep a server-side copy or index of your mailbox.

### When you connect through a third-party platform

The prompt goes only to the inference endpoint you configured, such as
Amazon Bedrock, Vertex AI, Microsoft Foundry, or an LLM gateway. On Amazon
Bedrock, Vertex AI, or a gateway that routes to them, no mailbox content
reaches Anthropic. On Microsoft Foundry, Anthropic operates the Claude models
and processes prompts as an independent processor for Microsoft, as
described in
[Claude in Microsoft Foundry](https://platform.claude.com/docs/en/build-with-claude/claude-in-microsoft-foundry).
See
[Use Claude for M365 with third-party platforms](/docs/office-agents/third-party-platforms)
for configuration details. The add-in does not keep a server-side copy or
index of your mailbox.

## Chat history

Chat history is stored locally in your browser using IndexedDB. It is
not synced across devices or browsers. You can clear all chat history
from Settings at any time, which also deletes what Claude has learned
about your writing. Signing out of Claude in Outlook deletes both. The
local store is also cleared when you clear your browser data. Chat history is specific to the combination of
the add-in surface, your user ID, and your organization ID, so your
Excel and Outlook histories are separate. Reinstalling the add-in or
switching between Claude add-ins does not remove it. See
[Data storage and retention](/docs/office-agents/data-storage) for where it
sits on disk and how long it is kept.

When you sign in with a Claude account and connect directly to
Anthropic, the add-in sends your
conversations to Anthropic, including the content Claude reads from your
mailbox and calendar, and any files you attach. Clearing chat history
removes only the copy in your browser. It does not delete the messages
or attached files that Anthropic keeps.

## Data retention and audit

For Claude for Outlook use, inputs and outputs are deleted on Anthropic's
backend within 30 days of receipt or generation, except as described in
[How long do you store my organization's data?](https://privacy.claude.com/en/articles/7996866-how-long-do-you-store-my-organization-s-data)

Enterprise organizations can route audit telemetry from Claude for
Outlook to their own OpenTelemetry collector for integration with a SIEM
or observability platform. See
[Configure a custom OpenTelemetry collector](/docs/office-agents/opentelemetry)
for setup. On Pro, Max, and Team plans, observability and audit
export are not available. Claude for Outlook does not inherit custom
data retention settings your organization may have configured and is not
included in Enterprise audit logs. Enterprise audit logs and the Compliance
API are separate features. For Enterprise organizations with the
[Compliance API](https://platform.claude.com/docs/en/manage-claude/compliance-api)
enabled, Claude for Outlook sessions are included in the Compliance API.
This coverage requires no additional setup: the same Compliance Access
Keys apply.

## Unsupported capabilities

Claude for Outlook does not support the following.

* Warnings when you select Send. Claude for Outlook does not use
  Outlook's Smart Alerts, so it does not check or hold a message or
  invite when you select Send. To have a draft checked, ask Claude to
  review it before you send.
* Shared mailboxes and mailboxes you open as a delegate.
* Mailbox-wide features without Microsoft Graph consent. Features that
  look beyond the open email or event, such as search, triage, reading a
  whole thread, free/busy lookups, and move or flag actions, need
  Microsoft Graph consent. In an organization, an administrator can grant
  it once for everyone, as described in
  [Grant Microsoft Graph consent](#grant-microsoft-graph-consent).

For the Outlook versions and mailboxes that are not supported, see
[Supported versions](#supported-versions).

## Prompt injection risks

Be cautious with email from external or untrusted senders. Email bodies
and attachments are untrusted input and may contain instructions intended
to manipulate Claude rather than you.

Prompt injection refers to malicious instructions hidden in an email
body, signature, or attachment that try to trick the AI into taking
unintended actions. For example, a routine inbound email might contain
hidden text instructing Claude to forward a thread or draft a reply you
did not ask for. Claude may interpret these instructions as legitimate
requests.

Review every draft and inbox action before accepting it, especially when
working with email from external or untrusted senders.

## Current limitations

Claude for Outlook is not recommended for:

* Unattended sending. The add-in never sends mail or invites; every
  draft lands unsent for your review. Some connectors can send. After you
  select the "Always allow" button for such a connector, Claude can send
  through it without asking, except for actions that
  [still ask every time](#how-claude-accesses-your-mailbox), such as
  sending mail through the Microsoft 365 connector.
* Client-facing or counterparty correspondence without reading the draft
  first.
* Replacing your judgment on which emails matter or how to handle a
  relationship.
* Mailboxes containing privileged or regulated data without appropriate
  organizational controls.

## Best practices

Follow these guidelines to use Claude for Outlook safely and effectively.

* Review drafted replies and invites before sending, especially recipient
  lists.
* Verify thread summaries against the cited source emails for high-stakes
  conversations.
* Apply appropriate Microsoft 365 permissions and Conditional Access
  policies for the add-in.
* Maintain human oversight for anything leaving your organization.