# Claude for M365 overview
Source: https://claude.com/docs/office-agents/overview

Claude for Excel, PowerPoint, Word, and Outlook.

Claude for M365 is a set of Claude-powered add-ins that work inside your Microsoft
365 apps. Chat with Claude about the file or email you have open, ask it
to read or edit content, and move work between Excel, PowerPoint, Word,
and Outlook without leaving the app.

For Google Docs, Google Sheets, and Google Slides, see
[Use Claude in Google Docs, Sheets, and Slides](https://support.claude.com/en/articles/16951679).

## What's available today

The pages below cover each surface and the features that span them.

* [Claude for Excel](/docs/office-agents/excel): read and write cells,
  formulas, formatting, pivot tables, and charts.
* [Claude for PowerPoint](/docs/office-agents/powerpoint): read, edit,
  and generate slides using your existing templates.
* [Claude for Word](/docs/office-agents/word): draft, redline, and
  review documents with tracked changes and comment-driven editing.
* [Claude for Outlook](/docs/office-agents/outlook): triage your inbox,
  draft replies in your voice, summarize threads, and find meeting times.
  Admins must complete a one-time
  [Microsoft Graph consent](/docs/office-agents/outlook#grant-microsoft-graph-consent)
  before deployment.
* [Work across M365 apps](/docs/office-agents/work-across-apps):
  Claude for Excel, PowerPoint, Word, and Outlook share conversation
  state, so actions in one app are informed by what happened in the
  others.
* [Connectors and Skills](/docs/office-agents/connectors-and-skills):
  extend Claude with external context and reusable task recipes.
* [Dictation](/docs/office-agents/dictation): speak prompts instead
  of typing them.

## Deployment

These pages cover enterprise admin setup and observability.

* [Use Claude for M365 with third-party platforms](/docs/office-agents/third-party-platforms):
  connect through Amazon Bedrock, Google Cloud Vertex AI, Microsoft Foundry,
  or an LLM gateway.
* [Security, admin auditability, and analytics](/docs/office-agents/enterprise-readiness):
  security architecture diagrams, OpenTelemetry audit, usage analytics,
  and spend tracking.
* [Configure a custom OpenTelemetry collector](/docs/office-agents/opentelemetry):
  route the audit trail to a collector you operate, with the
  configuration keys and span reference.
* [Data storage and retention](/docs/office-agents/data-storage):
  what the add-ins store on each device, what leaves the device, and how
  long it is kept.