# Performance and limits
Source: https://claude.com/docs/office-agents/performance

How Claude for M365 works with a busy Office app, the size limits to know, and what to do when Office slows down or stops responding.

Claude for M365 does its work inside your Office app. When a file has very
large ranges, many shapes, or heavy formulas, the app can slow down or stop
responding.<sup>[\[1\]](#cite-note-1)</sup> This happens with any heavy task in Office, with
or without Claude.

## Office runs one step at a time

Claude sends each step to Office and waits for Office to finish it. While
Office is busy, other actions can stall too.<sup>[\[1\]](#cite-note-1)</sup>

![Claude sends a step and waits. Office runs the step, for example a recalculation, a large read, or a big slide edit. At the wait limit, Claude reports a timeout, but Office is still running the step. The wait limit is 90 seconds for steps where Claude runs code, 5 minutes for other steps, and 2 minutes on the web. Stop and a timeout end Claude's wait, not the step Office already started.](https://mintcdn.com/claude-ai/_Xjykq_jOPUQ7vjH/images/office-agents/performance/perf-one-step.png?fit=max\&auto=format\&n=_Xjykq_jOPUQ7vjH\&q=85\&s=86e807e77450672873ddcbd4e16578d3)

Four habits reduce slowdowns.

* **Let each step finish**: do not click, type, edit, run macros, or start a
  data refresh while Claude works. If a refresh is already running, wait for
  it or stop it with Esc or Stop Refresh.<sup>[\[2\]](#cite-note-2)</sup> If Office asks whether to
  keep running the add-in, continue.<sup>[\[3\]](#cite-note-3)</sup>
* **Give Claude only what the task needs**: name the sheet and range, or
  copy the sheets you need into a new workbook.
* **Ask for large changes one step at a time**: split a big job into
  smaller requests.
* **Wait after a timeout**: let Office respond, save, then ask for a
  smaller step.

## Limits to know

These limits come from Claude for M365 and from Office itself.

| Limit | Value | What it means for you |
| - | - | - |
| Wait for a step where Claude runs code | 90 seconds | A heavy step can time out |
| Wait for other steps, such as writing cells | 5 minutes on the desktop, 2 minutes on the web | A heavy step can time out |
| Wait for a Word text edit | 30 seconds | A heavy edit can time out |
| Cells returned by one Claude read in Excel | 2,000 cells with data | Claude reads a large sheet in several steps |
| Cells Office reads from one range | 5,000,000<sup>[\[3\]](#cite-note-3)</sup> | A larger read can fail |
| One request in Excel on the web | 5 MB<sup>[\[3\]](#cite-note-3)</sup> | Large reads and writes can fail on the web |
| Command batches waiting in Office | 50<sup>[\[4\]](#cite-note-4)</sup> | More batches cause errors |
| Workbook opened in a browser | Up to 100 MB, depending on your subscription<sup>[\[5\]](#cite-note-5)</sup> | Open larger files in Excel on the desktop |
| Memory for 32-bit Excel | Up to 4 GB on 64-bit Windows<sup>[\[6\]](#cite-note-6)</sup> | Use 64-bit Office for large workbooks |

## File size and risk

Sessions with larger files more often end with a step that never finished.
This is how Claude for M365 detects an Office crash, a force quit, or a
reload. Larger files also mean longer sessions. The chart is directional,
based on what Claude for M365 usage shows.

![Directional chart of risk by file size. In Excel, measured by total used cells across all sheets, risk is lowest under 1 million cells, higher from 1 to 5 million, and highest over 5 million. In PowerPoint, measured by slides, risk is lowest under 100 slides, higher from 100 to 199, and highest at 200 or more. The chart shows direction, not measured values.](https://mintcdn.com/claude-ai/_Xjykq_jOPUQ7vjH/images/office-agents/performance/perf-risk.png?fit=max\&auto=format\&n=_Xjykq_jOPUQ7vjH\&q=85\&s=c018954e584a7b8fe3712b69b226f106)

The risk rises steadily, without a sharp threshold. Treat the bands as guides.

| File | Works well | Higher risk, so narrow your requests | Use at your own risk |
| - | - | - | - |
| Excel, total used cells across all sheets | Under 1 million | 1 to 5 million | Over 5 million |
| PowerPoint, slides | Under 100 | 100 to 199 | 200 or more |

To estimate the total for a workbook, go to each sheet and press Ctrl+End to
move to its last cell.<sup>[\[7\]](#cite-note-7)</sup> Multiply the number of the last row by the
number of the last column, then add the results for all sheets. A last cell
of Z100000 is column 26 and row 100,000, about 2.6 million cells. Formatting
on empty cells moves the last cell, so a sheet can count as larger than its
data.<sup>[\[7\]](#cite-note-7)</sup>

A single sheet above 5 million cells also passes the limit for one Office
read.<sup>[\[3\]](#cite-note-3)</sup>

## Limit what is open at once

Workbooks that you open in the same instance of Excel share one Excel
process, and each workbook has its own Claude pane.<sup>[\[8\]](#cite-note-8)</sup> Every pane
sends its commands to that process. Office queues the command batches it
receives, up to 50 at a time.<sup>[\[4\]](#cite-note-4)</sup> When the computer is short of CPU
or memory, the wait grows, and Excel can stall or crash.

![One Excel process contains three workbooks, each with its own Claude pane. The commands from all three panes go into a single command queue in the same process. The process runs on a computer with limited CPU and memory. When CPU and memory run short, waits grow and Excel can stall or crash. Keep only the files you need open.](https://mintcdn.com/claude-ai/_Xjykq_jOPUQ7vjH/images/office-agents/performance/perf-shared-process.png?fit=max\&auto=format\&n=_Xjykq_jOPUQ7vjH\&q=85\&s=524e1317ae5b08f66fe51b4dcf8373ae)

Other Office apps run in their own processes, but they share the same CPU and
memory. Office starts to monitor add-in memory when the device passes 80%
memory use.<sup>[\[3\]](#cite-note-3)</sup>

* Close the files you are not working in.
* For large files, work in one file at a time.
* When Claude works across Office apps, ask it to finish in one app before it
  moves to the next. See [Work across M365 apps](/docs/office-agents/work-across-apps).
* If Excel runs out of memory with several workbooks open, open Excel in a new
  instance.<sup>[\[8\]](#cite-note-8)</sup>

## Lighter files respond faster

A smaller used range and lighter formulas shorten the time Office needs for
each step.

### Make large workbooks lighter

Excel has built-in tools that show what makes a workbook heavy.

| Task | Where in Excel |
| - | - |
| See counts of cells, formulas, and objects | Review, Workbook Statistics<sup>[\[9\]](#cite-note-9)</sup> |
| Remove formatting from empty cells | Review, Check Performance<sup>[\[10\]](#cite-note-10)</sup> |
| Find hidden shapes and pictures | Home, Find & Select, Selection Pane<sup>[\[11\]](#cite-note-11)</sup> |

Save a copy of the workbook before you run Check Performance. It removes
formatting from cells that look empty, including cells used for pixel
art.<sup>[\[10\]](#cite-note-10)</sup>

If the workbook is still too large, copy the sheets you need into a new
workbook.<sup>[\[11\]](#cite-note-11)</sup>

### Ask for formulas that calculate fast

Some formulas make Excel recalculate far more cells than others. Ask Claude
for these forms.

* **Conditional sums and counts**: SUMIFS, COUNTIFS, and AVERAGEIFS. They
  calculate much faster than array formulas.<sup>[\[12\]](#cite-note-12)</sup>
* **Today's date**: TODAY in one cell, with other cells that refer to
  it.<sup>[\[11\]](#cite-note-11)</sup>
* **Direct references**: cell references in place of OFFSET and INDIRECT,
  which recalculate at each recalculation.<sup>[\[13\]](#cite-note-13)</sup>

### Pause calculation during large changes

Excel recalculates dependent formulas after every change. For large formula
changes, pause recalculation until Claude is done.

**1. Set calculation to manual**

On the Formulas tab, select Calculation Options, Manual.<sup>[\[14\]](#cite-note-14)</sup>
The option Automatic except for Data Tables skips only data tables.
Ordinary formulas still recalculate after every change.

**2. Ask Claude for the changes**

Claude writes the formulas without a recalculation after each one.

**3. Recalculate**

Press F9 when Claude is done. In Manual mode, formula results stay out of
date until you press F9.

**4. Check the results**

Ask Claude to verify the formulas after the recalculation.

**5. Turn automatic calculation back on**

Select Calculation Options, Automatic.

> [!NOTE]
>
> Manual calculation applies to every open workbook in Excel on the desktop.<sup>[\[15\]](#cite-note-15)</sup>
> In Excel on the web it applies only to the current workbook. In Manual mode,
> saving can recalculate the workbook.<sup>[\[14\]](#cite-note-14)</sup>

### Make large presentations lighter

Large pictures and media make a presentation larger.<sup>[\[16\]](#cite-note-16)</sup> Compress them
before you ask Claude for large changes.

| Task | Where in PowerPoint |
| - | - |
| Compress pictures | Picture Format, Compress Pictures, with "Apply only to this picture" cleared<sup>[\[16\]](#cite-note-16)</sup> |
| Compress audio and video | File, Info, Compress Media, in PowerPoint on Windows<sup>[\[17\]](#cite-note-17)</sup> |

Save a copy of the presentation before you compress. Deleting cropped picture
areas and discarding editing data cannot be undone.<sup>[\[16\]](#cite-note-16)</sup>

Ask Claude to change a few slides at a time.

## When Office stops responding

Use this table when Office stops responding during a request.

| Situation | What to do |
| - | - |
| Claude waits on a step | Wait. Do not click repeatedly. |
| Claude reports a timeout | Wait until Office responds, save, then ask for a smaller step. The step can still be running in Office. |
| Office closes | Reopen the file and look for the Document Recovery pane.<sup>[\[18\]](#cite-note-18)</sup> Start a new chat with a smaller request. |
| It happens often | Send your IT admin the transcript and the time of the problem. |

When something goes wrong, keep your work and the chat for your admin.

**1. Recover your work**

Reopen the app and look for the Document Recovery pane.<sup>[\[18\]](#cite-note-18)</sup>
In Excel, you can also go to File, Info, Manage Document, Recover Unsaved
Workbooks.<sup>[\[19\]](#cite-note-19)</sup>

**2. Download the chat**

In the Claude pane, select More options, then Download Transcript.

**3. Send it to IT**

Send the file and the time of the problem through your usual support
channel. The file contains your chat.

## Investigate a crash or hang

Windows, Office, and Claude each keep a record of what happened. Start with
the time of the problem, then check the records below in order. The Windows
and Office records exist on Windows only.

![Four sources of records, in order. First, the user: the time of the problem, which is the key to every record, and the transcript of what Claude was doing. Second, Windows only: Reliability Monitor with a daily crash and hang timeline, Event Viewer with event 1000 for a crash and 1002 for a hang, and Windows Error Reporting files for crashes and hangs. Third, Office: the Telemetry Log with add-in CPU and error events, which stays off until an admin enables it. Fourth, your collector: an OpenTelemetry trace for every user turn.](https://mintcdn.com/claude-ai/_Xjykq_jOPUQ7vjH/images/office-agents/performance/perf-where-to-look.png?fit=max\&auto=format\&n=_Xjykq_jOPUQ7vjH\&q=85\&s=d62ef0be87cdd199fb375df256ef2642)

### Collect the user's report

The time of the problem is the key to every other record. Ask the user for
the time, the Office app, and whether Office closed or stopped responding.

Then ask the user to select More options in the Claude pane, then Download
Transcript. The transcript shows what Claude was doing when the problem
started.

### Check Reliability Monitor

Reliability Monitor shows a daily timeline of app crashes and hangs. Use it
to confirm that the problem happened and to see how often it repeats.
Press Windows+R and run this command.<sup>[\[20\]](#cite-note-20)</sup>

```text theme={null}
perfmon /rel
```

### Read Event Viewer

Event Viewer separates a crash from a hang. Open Event Viewer, select
Windows Logs, then Application. Look for events from `EXCEL.EXE`,
`POWERPNT.EXE`, `WINWORD.EXE`, or `OUTLOOK.EXE` near the time of the
problem.

* **Event 1000**: a crash. The event names the faulting module.<sup>[\[21\]](#cite-note-21)</sup>
* **Event 1002**: a hang.<sup>[\[22\]](#cite-note-22)</sup>

### Find Windows Error Reporting files

Windows Error Reporting keeps a report for each crash or hang. The reports
are in one of two folders.<sup>[\[23\]](#cite-note-23)</sup>

The folder for the signed-in user:

```text theme={null}
%LOCALAPPDATA%\Microsoft\Windows\WER\ReportArchive
```

The folder for the whole machine:

```text theme={null}
C:\ProgramData\Microsoft\Windows\WER\ReportArchive
```

### Check the Office Telemetry Log

The Office Telemetry Log can list add-in CPU and runtime error
events.<sup>[\[24\]](#cite-note-24)</sup> It records events only after you turn on the
`EnableLogging` policy.<sup>[\[25\]](#cite-note-25)</sup> Microsoft no longer supports the
Office Telemetry Dashboard but keeps the log.<sup>[\[26\]](#cite-note-26)</sup>

After you turn on the policy, open this folder:

```text theme={null}
%LOCALAPPDATA%\Microsoft\Office\16.0\Telemetry
```

### Search your OpenTelemetry collector

Your collector can hold traces of what Claude did in each turn,
including steps that failed. Search it for traces at the time of the
problem. See
[Configure a custom OpenTelemetry collector](/docs/office-agents/opentelemetry).

## References

Microsoft documentation for the limits, steps, and file locations on this page.

<ol>
  <li>↑ [a](#cite-ref-1-a) [b](#cite-ref-1-b) “[Excel not responding, hangs, freezes or stops working](https://support.microsoft.com/en-us/excel/excel-not-responding-hangs-freezes-or-stops-working)”. *Microsoft Support*. “If you try to perform other actions while Excel is in use, Excel may not respond.” The page also lists whole-column references, many hidden objects, excessive styles, and large numbers of shapes as causes of slowness.</li>
  <li>[↑](#cite-ref-2) “[Refresh an external data connection in Excel](https://support.microsoft.com/en-us/office/refresh-an-external-data-connection-in-excel-1524175f-777a-48fc-8fc7-c8514b984440)”. *Microsoft Support*.</li>
  <li>↑ [a](#cite-ref-3-a) [b](#cite-ref-3-b) [c](#cite-ref-3-c) [d](#cite-ref-3-d) [e](#cite-ref-3-e) “[Resource limits and performance optimization for Office Add-ins](https://learn.microsoft.com/en-us/office/dev/add-ins/concepts/resource-limits-and-performance-optimization)”. *Microsoft Learn*.</li>
  <li>↑ [a](#cite-ref-4-a) [b](#cite-ref-4-b) “[Avoid using the context.sync method in loops](https://learn.microsoft.com/en-us/office/dev/add-ins/concepts/correlated-objects-pattern)”. *Microsoft Learn*. “Office supports no more than 50 batch jobs in the queue. Any more triggers errors.”</li>
  <li>[↑](#cite-ref-5) “[File size limits for workbooks in SharePoint](https://support.microsoft.com/en-us/office/file-size-limits-for-workbooks-in-sharepoint-9e5bc6f8-018f-415a-b890-5452687b325e)”. *Microsoft Support*.</li>
  <li>[↑](#cite-ref-6) “[Large Address Aware capability change for Excel](https://learn.microsoft.com/en-us/troubleshoot/microsoft-365-apps/excel/laa-capability-change)”. *Microsoft Learn*.</li>
  <li>↑ [a](#cite-ref-7-a) [b](#cite-ref-7-b) “[Locate and reset the last cell on a worksheet](https://support.microsoft.com/en-us/excel/locate-and-reset-the-last-cell-on-a-worksheet)”. *Microsoft Support*.</li>
  <li>↑ [a](#cite-ref-8-a) [b](#cite-ref-8-b) “[Tips for improving Excel's performance](https://support.microsoft.com/en-us/excel/tips-for-improving-excel-s-performance)”. *Microsoft Support*. The page advises opening Excel in a new instance when several workbooks in one instance run out of memory.</li>
  <li>[↑](#cite-ref-9) “[Check Workbook Statistics](https://support.microsoft.com/en-us/office/check-workbook-statistics-afa12d4b-9584-4826-99a8-33228467e006)”. *Microsoft Support*.</li>
  <li>↑ [a](#cite-ref-10-a) [b](#cite-ref-10-b) “[Cleanup cells in your workbook](https://support.microsoft.com/en-us/office/cleanup-cells-in-your-workbook-edcc579f-b82f-495b-8d31-e786cd11717b)”. *Microsoft Support*.</li>
  <li>↑ [a](#cite-ref-11-a) [b](#cite-ref-11-b) [c](#cite-ref-11-c) “[Clean up an Excel workbook so that it uses less memory](https://learn.microsoft.com/en-us/troubleshoot/microsoft-365-apps/excel/clean-workbook-less-memory)”. *Microsoft Learn*.</li>
  <li>[↑](#cite-ref-12) “[Excel performance: Tips for optimizing performance obstructions](https://learn.microsoft.com/en-us/office/vba/excel/concepts/excel-performance/excel-tips-for-optimizing-performance-obstructions)”. *Microsoft Learn*. “You should always use the SUMIFS, COUNTIFS, and AVERAGEIFS functions instead of array formulas where you can because they are much faster to calculate.”</li>
  <li>[↑](#cite-ref-13) “[Excel performance: Improving calculation performance](https://learn.microsoft.com/en-us/office/vba/excel/concepts/excel-performance/excel-improving-calculation-performance)”. *Microsoft Learn*. “A volatile function is always recalculated at each recalculation even if it does not seem to have any changed precedents.”</li>
  <li>↑ [a](#cite-ref-14-a) [b](#cite-ref-14-b) “[Change formula recalculation, iteration, or precision in Excel](https://support.microsoft.com/en-us/office/change-formula-recalculation-iteration-or-precision-in-excel-73fc7dac-91cf-4d36-86e8-67124f6bcce4)”. *Microsoft Support*. The page covers the Manual and Automatic except for Data Tables options, the desktop and web scope, and the "Recalculate workbook before saving" setting that Manual turns on.</li>
  <li>[↑](#cite-ref-15) “[How Excel determines the current mode of calculation](https://learn.microsoft.com/en-us/troubleshoot/microsoft-365-apps/excel/current-mode-of-calculation)”. *Microsoft Learn*. “Changing the calculation mode of one open document changes the mode for all open documents.”</li>
  <li>↑ [a](#cite-ref-16-a) [b](#cite-ref-16-b) [c](#cite-ref-16-c) “[Reduce the file size of your PowerPoint presentations](https://support.microsoft.com/en-us/powerpoint/reduce-the-file-size-of-your-powerpoint-presentations)”. *Microsoft Support*. “if you delete the cropped picture data, you won't be able to restore it.” Discarding editing data also cannot be restored.</li>
  <li>[↑](#cite-ref-17) “[Compress your media files](https://support.microsoft.com/en-us/powerpoint/compress-your-media-files)”. *Microsoft Support*.</li>
  <li>↑ [a](#cite-ref-18-a) [b](#cite-ref-18-b) “[Help protect your files in case of a crash](https://support.microsoft.com/en-us/office/collab-files/help-protect-your-files-in-case-of-a-crash)”. *Microsoft Support*.</li>
  <li>[↑](#cite-ref-19) “[Recover an earlier version of an Office file](https://support.microsoft.com/en-us/office/collab-files/recover-an-earlier-version-of-an-office-file)”. *Microsoft Support*.</li>
  <li>[↑](#cite-ref-20) “[perfmon](https://learn.microsoft.com/en-us/windows-server/administration/windows-commands/perfmon)”. *Microsoft Learn*. “/rel | Starts the Reliability Monitor.”</li>
  <li>[↑](#cite-ref-21) “[Troubleshoot application or service crashing behavior](https://learn.microsoft.com/en-us/troubleshoot/windows-server/performance/troubleshoot-application-service-crashing-behavior)”. *Microsoft Learn*. “The Event ID 1000 with the Error level is the actual application crashing event.”</li>
  <li>[↑](#cite-ref-22) “[Excel freeze: Application Hang error](https://learn.microsoft.com/en-us/answers/questions/5132051/excel-freeze-application-hang-error)”. *Microsoft Q\&A*. This is a community answer. Microsoft has no official page that names event 1002.</li>
  <li>[↑](#cite-ref-23) “[Troubleshooting a failover cluster using Windows Error Reporting](https://learn.microsoft.com/en-us/windows-server/failover-clustering/troubleshooting-using-wer-reports)”. *Microsoft Learn*. “Windows Error Reporting Reports are stored in %ProgramData%\Microsoft\Windows\WER”. The per-user folder comes from “[Windows Error Reporting (WER) for developers](https://learn.microsoft.com/en-us/archive/blogs/oanapl/windows-error-reporting-wer-for-developers)”. *Microsoft Learn, archived*. “The reports are usually saved at %localAppData%\Microsoft\Windows\WER”.</li>
  <li>[↑](#cite-ref-24) “[Troubleshooting Office files and custom solutions with the telemetry log](https://learn.microsoft.com/en-us/office/client-developer/shared/troubleshooting-office-files-and-custom-solutions-with-the-telemetry-log)”. *Microsoft Learn*. , which lists the add-in events "Add-in used too much CPU" and "Add-in encountered runtime error".</li>
  <li>[↑](#cite-ref-25) “[Deploy Office Telemetry Dashboard](https://learn.microsoft.com/en-us/office/compatibility/deploy-telemetry-dashboard)”. *Microsoft Learn*. “By default, data collection is disabled in Office.” The page gives the `%localappdata%\Microsoft\Office\16.0\Telemetry` path and the `EnableLogging` setting.</li>
  <li>[↑](#cite-ref-26) “[Removal of Office Telemetry Dashboard from Microsoft 365 Apps for enterprise](https://learn.microsoft.com/en-us/office/compatibility/telemetry-dashboard-removal)”. *Microsoft Learn*. “Office Telemetry Log isn't being removed and is still available on client devices running Windows.”</li>
</ol>