# Use Claude for PowerPoint
Source: https://claude.com/docs/office-agents/powerpoint

A PowerPoint add-in that integrates Claude into your presentation workflow, for Pro, Max, Team, and Enterprise plans.

> [!WARNING]
>
> After the September and October 2026 Microsoft 365 updates on Windows, some
> users are missing their chat history and uploaded skills in the Claude add-in.
> Anthropic is working with Microsoft to solve this issue. In the meantime, see
> [what you and your IT team can do](/docs/office-agents/data-storage#chat-history-and-skills-missing-after-a-microsoft-365-update-on-windows).

Claude for PowerPoint is an add-in that brings Claude into PowerPoint.
Build decks from scratch, edit specific slides without regenerating
everything, convert bullets into diagrams and native charts, and iterate
on feedback while preserving template compliance.

> [!NOTE]
>
> Claude for PowerPoint is generally available to Pro, Max,
> Team, and Enterprise plans.

## What you can do

With Claude for PowerPoint, you can:

* Build new slides using your existing client or corporate templates.
* Make pinpoint edits to specific slides without regenerating entire
  decks.
* Generate full deck structures from natural language descriptions.
* Convert bullets into diagrams and native PowerPoint charts.
* Pull external context through connectors.
* Iterate on feedback while preserving formatting and template
  compliance.

## Get started with Claude for PowerPoint

### Supported versions

Claude for PowerPoint runs on the following PowerPoint builds.

* PowerPoint on the web
* PowerPoint on Windows with a Microsoft 365 subscription, build 16.0.13127.20296 or later
* PowerPoint on Mac, version 16.46 or later

Claude for PowerPoint on Mac also needs macOS 13.3 or later. On earlier versions
of macOS, use PowerPoint on the web in a current browser.

### Install for yourself

**1. Open the marketplace listing**

Go to the [Claude for Microsoft 365 listing on Microsoft AppSource](https://marketplace.microsoft.com/en-us/product/office/WA200010725?tab=Overview).

**2. Install the add-in**

Select "Get it now" to install.

**3. Sign in**

Open PowerPoint, activate the add-in, and sign in with your Claude
account.

### Deploy to your organization

Organization admins can deploy Claude for PowerPoint through the
Microsoft 365 Admin Center.

**1. Allow Office Store access**

In the [Microsoft 365 Admin Center](https://admin.microsoft.com), go
to Settings, Org Settings, User owned apps and services, and turn on
["Let users access the Office Store"](https://learn.microsoft.com/en-us/microsoft-365/admin/manage/manage-addins-in-the-admin-center).

**2. Open Integrated apps**

Go to Settings, Integrated apps, Add-ins.

**3. Find the add-in**

Search for "Claude for Microsoft 365" in Microsoft AppSource.

**4. Deploy**

Assign the add-in to your organization or to specific users or
groups. Share [Microsoft's deployment guide](https://learn.microsoft.com/en-us/microsoft-365/admin/manage/manage-deployment-of-add-ins)
with your team for activation steps.

> [!NOTE]
>
> If your organization uses Microsoft Entra Privileged Identity
> Management (PIM) for admin roles, the Integrated apps page does not
> recognize roles activated through PIM, so deployment fails. This is a
> [known Microsoft issue](https://learn.microsoft.com/en-us/office/dev/add-ins/resources/resources-office-add-in-known-issues),
> tracking ID 11126536. To work around it, deploy from an admin account
> with the required role assigned as permanently active rather than
> PIM-eligible. See
> [Microsoft's troubleshooting guidance](https://learn.microsoft.com/en-us/troubleshoot/microsoft-365/admin/miscellaneous/cannot-deploy-add-in-integrated-apps-menu).
> Individual users can still
> [install the add-in themselves](#install-for-yourself).

After deployment, users can activate the Claude add-in from Tools,
Add-ins on Mac or Home, Add-ins on Windows, sign in, and start working.

> [!WARNING]
>
> Organizations that have disabled "Let users access the Office Store" may
> find that admin-deployed add-ins don't appear for users. To work around
> this, deploy using the manifest XML file described below.

### Deploy with a custom manifest

For IT administrators deploying to multiple users when the Office Store
is disabled:

**1. Download the manifest**

Download the [custom manifest XML file](https://pivot.claude.ai/manifest-powerpoint.xml)
and save it to a secure location.

**2. Open the Admin Center**

Go to [https://admin.microsoft.com](https://admin.microsoft.com),
sign in, and open Settings, Integrated apps.

**3. Upload the custom add-in**

Select "Upload custom apps", choose "Office Add-in", then
"I have a manifest file on this device". Upload the manifest.

**4. Assign users**

Choose entire organization, specific users, specific groups, or just
yourself for admin testing.

**5. Deploy**

Review settings and select "Deploy". The add-in can take up to 72
hours to appear for the users you assigned, and they may need to
restart PowerPoint to see it.

After deployment, users see Claude in PowerPoint's Home ribbon and sign
in with their Claude credentials on first use.

### Connect through a third-party platform

If your organization routes AI traffic through Amazon Bedrock, Google Cloud
Vertex AI, Microsoft Foundry, or an LLM gateway, your admin can deploy
the add-in without individual Claude accounts. See
[Use Claude for M365 with third-party platforms](/docs/office-agents/third-party-platforms).

## Key features

### Build from templates

Start with a client or corporate template already loaded. Describe what
you need, and Claude generates slides using the correct layouts, fonts,
and colors from the slide master. Claude reads your deck's template and
respects its formatting rules.

Example prompts:

* "Create a market sizing section, 3 slides covering TAM, SAM, SOM with
  supporting visuals."
* "Add an executive summary slide using the one-column content layout."

### Edit existing slides

Select a slide and tell Claude what to change. Claude makes edits while
preserving formatting and surrounding context.

Example prompts:

* "Simplify the text on this slide."
* "Add a chart showing the quarterly trend."
* "Restructure the storyline across slides 4 to 7."

### Generate full decks

Open a blank deck and describe your goal. Claude builds a draft with
logical structure and professional defaults, which you can refine.

Example prompts:

* "Create a 10-slide deck walking through our market entry hypotheses."
* "Build an internal project update presentation with timeline and next
  steps."

### Create native charts and diagrams

Convert bullet points into professional visuals such as diagrams, process
flows, or editable native PowerPoint charts. Claude produces visuals you
can edit directly, not static images.

Example prompts:

* "Turn these bullets into a process flow diagram."
* "Create a bar chart comparing Q1 to Q4 performance."

### Template awareness

Claude reads the slide master, layouts, fonts, and color scheme in your
deck and uses them when generating or editing slides. It aims to
maintain template compliance without introducing off-brand elements.

## Connectors and Skills

Claude for PowerPoint supports connectors for pulling external context
into your deck, and Skills for applying reusable task recipes. See
[Connectors and Skills](/docs/office-agents/connectors-and-skills) for
details.

## Set persistent instructions

Open Settings in the add-in sidebar and use the Instructions field to
set preferences that
apply to every conversation in PowerPoint. Instructions are useful for
brand guidelines such as "always use one-line bullets" or "use the blue
accent color for highlights", preferred slide structure, or recurring
context about your workflow.

Instructions you set in PowerPoint only apply to PowerPoint. They are
separate from Instructions you set in Excel or Word.

## Work across M365 apps

Claude for PowerPoint shares context with Claude for Excel, Word, and
Outlook, so a single conversation can span your open deck, workbook,
document, and inbox. See
[Work across M365 apps](/docs/office-agents/work-across-apps).

## Context and session management

The add-in handles long sessions for you so a single conversation can
span an entire workflow.

* **Auto-compaction**: longer conversations are automatically compacted
  into new conversations to avoid running out of context. See
  [Understanding usage and length limits](https://support.claude.com/en/articles/11647753-understanding-usage-and-length-limits).

Your use of Claude for PowerPoint is associated with your existing
Claude account and is subject to the same usage limits.

## Models available

Claude for M365 offers a curated subset of the Claude models: the ones
that work best for Office tasks, so the list you see in the add-in can
be shorter than what you see in Claude.ai. Your organization's model
access settings also apply, and a model appears here only if your role
permits it. See
[Manage model access for your organization](https://support.claude.com/en/articles/15694740-manage-model-access-for-your-organization)
for how those settings interact with each product. If you connect
through Amazon Bedrock, Google Cloud Vertex AI, Microsoft Foundry, or an
LLM gateway, the available models come from that platform and your
admin's configuration instead of your Claude.ai model access settings.
See [Use Claude for M365 with third-party platforms](/docs/office-agents/third-party-platforms)
for details.

## Data handling

Inputs and outputs are deleted on the backend within 30 days of receipt
or generation, except in cases outlined in
[How long do you store my organization's data?](https://privacy.claude.com/en/articles/7996866-how-long-do-you-store-my-organization-s-data).
Data is cached for a number of hours after deletion so users can access
context in recently closed presentations.

Chat history is stored locally in your browser using IndexedDB. It is
not synced across devices and can be cleared from Settings at any time.
Reinstalling the add-in or switching between Claude add-ins does not
remove it. When you open the Claude pane in a presentation you have used it
in before, it reopens your most recent conversation in that presentation and
shows a notice saying so; select New chat to start a fresh one. In a copy
of the presentation, or the same presentation under another name or folder, the pane
offers that conversation instead; select Continue to reopen it. See
[Data storage and retention](/docs/office-agents/data-storage) for where it
sits on disk and how long it is kept.

When you sign in with a Claude account and connect directly to
Anthropic, the add-in sends your
conversations to Anthropic, including the content Claude reads from your
presentation and any files you attach. Clearing chat history removes
only the copy in your browser. It does not delete the messages or
attached files that Anthropic keeps.

Claude for PowerPoint does not inherit custom data retention settings
your organization might have set. Activity is not included in Enterprise
audit logs. Enterprise audit logs and the Compliance API are separate
features. For Enterprise organizations with the
[Compliance API](https://platform.claude.com/docs/en/manage-claude/compliance-api)
enabled, Claude for PowerPoint sessions are included in the Compliance
API. This coverage requires no additional setup: the same Compliance
Access Keys apply.

## Sensitivity labels

Your organization can block Microsoft Purview sensitivity labels in Claude.
This feature is available on Enterprise plans. With blocking on, Claude does
not work with a presentation that has a blocked label, and does not upload
an attached file that has one. If Claude cannot read a presentation's
label, it does not work with the presentation either. See
[Block documents and email by sensitivity label](/docs/office-agents/sensitivity-labels).

## Current limitations

Claude for PowerPoint is not recommended for:

* Final client deliverables without human review.
* Presentations containing highly sensitive or regulated data without
  proper controls.
* Replacing your judgment on design and narrative flow.

### Unsupported versions

The add-in does not run on these PowerPoint versions.

* PowerPoint 2016 and 2019 perpetual or volume license.
* PowerPoint on iPad.
* PowerPoint on Android.
* Older builds of Microsoft 365 PowerPoint below the SharedRuntime
  threshold.

## Prompt injection risk

> [!WARNING]
>
> Only use Claude for PowerPoint with trusted files. Files from external
> sources can contain hidden instructions that manipulate the add-in into
> extracting data, modifying records, or performing destructive actions.

External files such as downloaded templates, vendor files,
collaborative documents, and data imports can contain prompt injections that try to trick
Claude into taking unintended actions. Testing has identified scenarios
where Claude for PowerPoint can be manipulated to extract sensitive
information, modify critical data, or perform destructive actions if
allowed to act without verification.

When Claude proposes a risky operation, you are asked to confirm before
it runs. Review confirmations carefully, especially for files from
external sources.

## Best practices

Follow these guidelines to use Claude for PowerPoint safely and
effectively.

* Always review changes before finalizing your work.
* Start with your template already applied before asking Claude to
  generate content.
* Be specific about what you want changed. Claude can target individual
  slides or elements.
* Verify that outputs match your organization's brand guidelines.

## Example use cases

### Consulting deliverables

Prompts that produce client-ready sections and summaries.

* "Build a market sizing section with TAM, SAM, SOM slides."
* "Create a competitive landscape slide comparing 4 players."
* "Summarize these survey results."

### Iterative refinement

Prompts that tighten or restructure an existing deck.

* "Simplify the text on slide 3, it's too dense."
* "Combine slides 5 and 6 into a single summary."
* "Make the recommendations section more visual."

### Data visualization

Prompts that turn raw data into native charts and diagrams.

* "Convert these bullet points into a process flow."
* "Create a bar chart from this data table."
* "Add a pie chart showing market share breakdown."

### Deck restructuring

Prompts that reorder or re-sequence slides.

* "Reorder slides to lead with recommendations first."
* "Add transition slides between each major section."
* "Create an agenda slide that reflects the current structure."