# Block documents and email by sensitivity label
Source: https://claude.com/docs/office-agents/sensitivity-labels

How Claude for Excel, PowerPoint, Word, and Outlook handle documents and email that have a Microsoft Purview sensitivity label your organization blocks.

Your organization can choose Microsoft Purview sensitivity labels that
Claude for Excel, PowerPoint, Word, and Outlook do not work with. While a
document or email has a blocked label, Claude does not read it, and the
task pane shows a message instead.

> [!NOTE]
>
> Sensitivity label blocking is available on Enterprise plans. It applies when
> you sign in with an account in your Claude organization. If your
> organization manages the add-ins from the Enterprise Admin Console, set
> document access policies on the console's Office Agents page instead. See
> [Change settings or turn off sign-in](/docs/office-agents/admin-console#change-settings-or-turn-off-sign-in).
> If you connect through Amazon Bedrock, Google Cloud Vertex AI,
> Microsoft Foundry, an API key, or a gateway, use `access_policies` instead. See
> [Admin feature controls](/docs/office-agents/third-party-platforms#admin-feature-controls).

## Set up label blocking

Owners and Primary Owners connect their Microsoft Entra tenant and choose
the labels in Claude Organization settings. One list covers the add-ins and
the Microsoft 365 connector. See
[Block files and email from Claude by sensitivity label](https://support.claude.com/en/articles/18549037)
for the steps.

Checking email labels in Outlook also needs a Microsoft 365 admin to
[grant Microsoft Graph consent](/docs/office-agents/outlook#grant-microsoft-graph-consent).
Grant it before you block a label. Otherwise, received email shows "Can't
check this email's label".

In the add-ins, labels are blocked for members who are signed in with an
account in that Claude organization. If another Claude organization has
also connected your tenant, the add-ins block the labels that either
organization chose.

An add-in that was open before your organization blocked its first label
does not check labels until you reopen it. After later changes, wait 15
minutes, then reload the add-in and reopen the document if you have it
open.

## Check that blocking works

Use a Word, Excel, or PowerPoint file with a blocked label that does not
apply encryption, and an email with a blocked label sent from another
account. Allow a few minutes after you label them, and 15 minutes after you
change the list. Open the file and select the email. The task pane shows
that Claude is unavailable. Attach the file in another document, and it is
not uploaded.

## Excel, PowerPoint, and Word

Claude reads the label from the document on your device.

| You see | What it means | What to do |
| - | - | - |
| "Claude is unavailable for this document" | The document has a blocked label. | Use a different document, or ask your admin. |
| "Can't verify this document" | Claude cannot read the document's label, for example because the document is password-protected. | Select "Try again" if the screen has it. On the web, open the document in the desktop app. Otherwise, use a different document or ask your admin. |
| "Can't check your organization's policy" | Claude could not load your organization's list, and this device already knows that your organization blocks labels. | Check your connection, then select "Try again". |
| "Restricted by your organization's access policy and not uploaded" | The file you attached has a blocked label, or its label cannot be read. | Attach a different file. |

Labels are checked in the document you have open, and in current Office
formats and PDF files you attach. While your organization blocks at least
one label:

* Office 97-2003 files and encrypted files cannot be attached.
* Encrypted documents in Word and Excel for the web are blocked because
  Office for the web does not let Claude read the label. Open them in the
  desktop app.
* A label you apply while the pane is open takes effect when you return to
  the pane or reload it.

## Outlook

Claude reads a received email's label through Microsoft Graph, and a
draft's label from Outlook.

| You see | What it means | What to do |
| - | - | - |
| "Claude is unavailable for this email" | The email or draft has a blocked label. | Select another email, or ask your admin. |
| "Can't check this email's label" | Claude could not read the label, or could not load your organization's list. | Select "Try again" and finish the Microsoft sign-in. If the screen says "This Outlook client doesn't support Microsoft Graph sign-in", update Outlook or use Outlook on the web. Otherwise, ask your admin to check [Microsoft Graph consent](/docs/office-agents/outlook#grant-microsoft-graph-consent). |

Lists and searches leave out blocked email, and email whose label cannot be
read. While your organization blocks at least one label:

* Claude cannot forward an email that has any attachment, including inline
  images.
* Claude does not read an attached PDF, or Office file in a current format,
  that has a blocked label or a label Claude cannot read.
* Searches of the whole mailbox leave out Deleted Items and Junk Email, and
  Claude may not be able to list subfolders.
* In some older versions of Outlook, every draft shows "Can't check this
  email's label". Update Outlook or use Outlook on the web.
* Email in a shared or delegated mailbox shows "Can't check this email's
  label". Claude for Outlook does not support these mailboxes.

A label change on a draft normally shows in the pane at once. If it does
not, Claude reads the label again the next time you act in the pane.

## What is not covered

Label blocking does not cover these cases:

* **Text in other places**: text you paste or type, and quoted text in a
  reply, forward, or draft, unless that reply, forward, or draft itself has
  a blocked label.
* **Embedded and linked content**: embedded files, links, formulas or
  fields that point to other files.
* **Subjects when you select several emails**: Claude can see the subjects
  of the emails you select, including blocked ones.
* **Devices without the list**: if the add-in cannot load the list, for
  example the first time you open the add-in on a device, Claude may read
  and work with content that has a blocked label until the list loads.
* **Other attachments and files**: images, text files, archives, attached
  emails, and cloud links have no label check of their own. On an email
  that is not blocked, older `.doc`, `.xls`, and `.ppt` attachments are not
  checked either.
* **Calendar items**: meetings and events are not checked.
* **Deliberate workarounds**: label blocking helps prevent accidental use.
  It does not stop someone who deliberately works around it.

> [!WARNING]
>
> When enabled, Claude is restricted from reaching files with specific Purview
> labels, even if the user has access to them normally. Not all files or
> surfaces are covered, so this setting should not replace your organization's
> own access controls. [Learn more](https://support.claude.com/en/articles/18549037)

## Related

These pages cover the add-ins, security, and storage in more detail:

* [Use Claude for Outlook](/docs/office-agents/outlook)
* [Security, admin auditability, and analytics](/docs/office-agents/enterprise-readiness)
* [Data storage and retention](/docs/office-agents/data-storage)
* [Block files and email from Claude by sensitivity label](https://support.claude.com/en/articles/18549037)