# Use Claude for M365 with third-party platforms
Source: https://claude.com/docs/office-agents/third-party-platforms

Deploy the Office add-ins through Amazon Bedrock, Google Cloud Vertex AI, Microsoft Foundry, or an LLM gateway, without individual Claude accounts.

> [!WARNING]
>
> After the September and October 2026 Microsoft 365 updates on Windows, some
> users are missing their chat history and uploaded skills in the Claude add-in.
> Anthropic is working with Microsoft to solve this issue. In the meantime, see
> [what you and your IT team can do](/docs/office-agents/data-storage#chat-history-and-skills-missing-after-a-microsoft-365-update-on-windows).

Organizations using Amazon Bedrock, Google Cloud Vertex AI,
Microsoft Foundry, or an LLM gateway can deploy Claude's Office add-ins without
requiring individual Claude accounts. The add-in connects through your
organization's infrastructure, sends prompts to the provider your
organization chooses, and receives Claude's responses from it. See
[What Anthropic collects](#what-anthropic-collects) for what reaches
Anthropic on Amazon Bedrock, Google Cloud Vertex AI, and
Microsoft Foundry.

Azure AI Foundry is the former name of Microsoft Foundry.

## Connection paths

Four connection paths are available. Your IT admin selects one during
deployment. End users see the same interface regardless.

| Path | How it works |
| - | - |
| LLM gateway | Requests route through your gateway (LiteLLM, Portkey, Kong, and others) to your chosen provider. Matches the pattern used by Claude Code. |
| Bedrock direct | The add-in authenticates via Microsoft Entra ID and calls Amazon Bedrock directly without intermediaries. |
| Vertex AI direct | The add-in authenticates through Google OAuth and calls Vertex AI directly. |
| Foundry direct | The add-in calls your Microsoft Foundry resource directly, authenticating with each user's Microsoft Entra ID token (keyless) or with the resource API key. |

## Requirements by connection path

All paths need:

* Claude for Excel, PowerPoint, Word, or Outlook installed from
  Microsoft AppSource or via admin deployment.
* Microsoft 365 with Entra ID for admin consent and token issuance.
* For Outlook: Microsoft Graph admin consent for `Mail.ReadWrite`,
  `Calendars.Read`, `User.Read`, and `offline_access`, granted via
  Anthropic's app or your own Entra app registration.
* For Outlook: Claude Opus 4.7 or later, or Claude Sonnet 5 or later,
  available on your connection path.

| Path | Additional requirements |
| - | - |
| LLM gateway | Gateway URL and API token from your IT team. |
| Bedrock direct | AWS account with Claude model access enabled in target region. IAM OIDC identity provider and role configured to trust Microsoft Entra ID tokens. |
| Vertex AI direct | Google Cloud project with Vertex AI API enabled and Claude model access. Google OAuth client configured with the add-in's redirect URI. |
| Foundry direct | Microsoft Foundry resource with at least one Claude model deployed. Deployment names must use default model IDs (for example, `claude-opus-4-8`), not custom names. Then one credential path: **keyless**, your own Entra app registration with the Azure Cognitive Services `user_impersonation` delegated permission (admin-consented) and users holding the Cognitive Services User role on the resource (see [Foundry direct without an API key](#foundry-direct-without-an-api-key)); or the resource API key from Azure Portal, your Foundry resource, Keys and Endpoint, KEY 1. |

Your organization's IT team manages these resources. Anthropic cannot
provide or reset credentials.

> [!NOTE]
>
> Bedrock direct does not support AWS GovCloud (US) regions. An alternative
> is an [LLM gateway](#gateway-requirements-for-it-teams) that your
> organization operates. Anthropic has not tested a gateway with Amazon
> Bedrock in GovCloud.

## Network allowlist

The add-in requires access to specific domains. The required domains
differ depending on whether your organization uses the Anthropic API
directly (1P) or a third-party platform (3P).

> [!NOTE]
>
> In all configurations, prompts and responses travel only to your chosen
> inference provider. Domains pointing to Anthropic (such as
> `pivot.claude.ai`) serve the add-in's interface, feature configuration,
> and operational telemetry, not prompt or response content.
>
> [Dictation](/docs/office-agents/dictation) is an exception. It is available
> only when users sign in with a Claude account and inference goes to
> `api.anthropic.com`. The add-in sends the user's Claude access token and
> streams the user's audio over a WebSocket connection to `pivot.claude.ai`,
> which forwards them to Anthropic's transcription service and returns the
> transcribed text.
>
> Icon search in PowerPoint is another exception. Like dictation, it is
> available only when users sign in with a Claude account and inference goes
> to `api.anthropic.com`. When Claude searches Microsoft's icon library, the
> add-in sends the search words that Claude writes to `pivot.claude.ai`,
> which passes them to Microsoft's icon service. The words can reflect the
> conversation or the presentation. The request to Microsoft does not include
> the user's account or email address.

### Anthropic API (1P)

Use this table if your organization signs in with Claude accounts and
inference goes to `api.anthropic.com`.

| Domain | Required when | Purpose |
| - | - | - |
| `pivot.claude.ai` | Always | Add-in host serving task pane UI, analytics, icon search through Microsoft's icon service, skill downloads, telemetry, and the WebSocket relay for dictation audio. |
| `claude.ai` | Always | Anthropic OAuth sign-in and feature-flag evaluation. |
| `hcaptcha.com`, `*.hcaptcha.com` | Always | hCaptcha browser check on the `claude.ai` sign-in and approval pages, which open in the user's web browser. If these domains are blocked, the sign-in approval can fail with a message that the browser couldn't be verified. |
| `assets-proxy.anthropic.com` | Always | Scripts and stylesheets for the `claude.ai` sign-in and approval pages, which open in the user's web browser. If this domain is blocked, the approval page can't finish loading, and the sign-in can't be approved. |
| `api.anthropic.com` | Always | Claude inference API, file uploads, code-execution containers, each user's list of MCP connectors, and [diagnostic traces](/docs/office-agents/data-storage#what-leaves-the-device). |
| `appsforoffice.microsoft.com` | Always | Microsoft Office.js runtime script (required by all Office add-ins). |
| `ajax.aspnetcdn.com` | Always | Microsoft Ajax JavaScript Library, which Office and Office add-ins use. Microsoft lists this domain as required for Microsoft 365. |
| `login.microsoftonline.com` | If using Outlook | Microsoft Entra ID sign-in via Nested App Auth for the Graph token. |
| `o1158394.ingest.us.sentry.io` | Optional | Crash and error reporting; blocking degrades diagnostics only. |
| `mcp-proxy.anthropic.com` | If using MCP connectors | Proxy for MCP connector tool calls. |
| `bridge.claudeusercontent.com` | If using work across apps | WebSocket bridge for the work-across-apps feature. |
| `graph.microsoft.com` | If using Outlook | Microsoft Graph mailbox and calendar API. |

If your organization has
[IP allowlisting](https://support.claude.com/en/articles/13200993-restrict-access-to-claude-with-ip-allowlisting)
enabled for Claude, route `bridge.claudeusercontent.com` through the same
proxy egress as `claude.ai` and `api.anthropic.com`, for example by
placing it in the same Zscaler app segment or Netskope steering policy. If
you cannot route it that way, add the egress address your proxy uses for
that domain to your organization's Claude IP allowlist, but only when that
address is dedicated to your organization: a shared proxy egress range also
admits the proxy vendor's other customers.

Anthropic checks connections to `bridge.claudeusercontent.com` against your
organization's Claude IP allowlist using the address they arrive from. If
your proxy sends traffic for that domain out through an address that is not
on that allowlist,
[work across apps](/docs/office-agents/work-across-apps) stops while the rest of
the add-in keeps working.

### Third-party platforms (3P)

Use this table if your organization signs in with Microsoft Entra ID
and inference goes to your LLM gateway, Bedrock, Vertex AI, or
Microsoft Foundry.

| Domain | Required when | Purpose |
| - | - | - |
| `pivot.claude.ai` | Always | Add-in host serving task pane UI, analytics, and telemetry. |
| `claude.ai/api/` | Always | Feature-flag evaluation without sign-in. |
| `appsforoffice.microsoft.com` | Always | Microsoft Office.js runtime script. |
| `ajax.aspnetcdn.com` | Always | Microsoft Ajax JavaScript Library, which Office and Office add-ins use. Microsoft lists this domain as required for Microsoft 365. |
| `login.microsoftonline.com` | Always | Microsoft Entra ID sign-in via Nested App Auth; reads admin config and issues tokens. |
| `o1158394.ingest.us.sentry.io` | Optional | Crash and error reporting; blocking degrades diagnostics only. |
| Your LLM gateway URL | If using LLM gateway | Organization's LLM gateway for inference. |
| `sts.amazonaws.com` | If using Bedrock direct | AWS STS for exchanging Entra ID token for temporary Bedrock credentials. |
| `bedrock-runtime.<region>.amazonaws.com` | If using Bedrock direct | Bedrock inference endpoint; replace `<region>` with your configured AWS region. |
| `accounts.google.com` | If using Vertex AI direct | Google OAuth consent screen. |
| `oauth2.googleapis.com` | If using Vertex AI direct | Google OAuth token exchange and refresh. |
| `aiplatform.googleapis.com` | If using Vertex AI direct | Vertex AI global inference endpoint. |
| `<region>-aiplatform.googleapis.com` | If using Vertex AI direct | Vertex AI regional inference endpoint; replace `<region>` with your GCP region. |
| `aiplatform.us.rep.googleapis.com`, `aiplatform.eu.rep.googleapis.com` | If using Vertex AI direct with region `us` or `eu` | Vertex AI multi-region inference endpoints. |
| `<resource>.services.ai.azure.com` | If using Foundry direct | Microsoft Foundry inference endpoint; replace `<resource>` with your resource name. |
| Your Vertex AI gateway URL | If using Vertex AI direct through your own gateway | The gateway or proxy set in `gcp_base_url`. Connections made while it is set do not call `aiplatform.googleapis.com` or `<region>-aiplatform.googleapis.com`. Google sign-in still uses `accounts.google.com` and `oauth2.googleapis.com`. |
| Your Foundry gateway URL | If using Foundry direct through your own gateway | The gateway or proxy set in `azure_base_url`. Connections made while it is set do not call `<resource>.services.ai.azure.com`. |
| Your MCP server URLs | If using connectors | The remote MCP servers listed in `mcp_servers`. The task pane calls them directly from the user's machine, so each must allow CORS for `https://pivot.claude.ai`. For servers that use OAuth sign-in, the same applies to their authorization server. See [Connector requirements for IT teams](#connector-requirements-for-it-teams). |
| `graph.microsoft.com` | If using Outlook | Microsoft Graph mailbox and calendar API. |

## Deploy the add-in for your organization

Use the `claude-for-msft-365-install` plugin to configure and deploy the add-in
across your organization. The plugin provisions cloud resources (for
Bedrock or Vertex AI direct), generates the add-in manifest, and obtains
admin consent in a single guided flow.

### Run the setup wizard

[Install the plugin](https://github.com/anthropics/financial-services/tree/main/claude-for-msft-365-install)
from the financial services marketplace, then run the setup wizard
from inside Claude.

Add the marketplace in your shell:

```bash theme={null}
claude plugin marketplace add anthropics/financial-services
```

Install the plugin:

```bash theme={null}
claude plugin install claude-for-msft-365-install@claude-for-financial-services
```

Keep the plugin current before each deployment. List installed plugins
with `claude plugin list` and compare your version against the
[latest published version](https://github.com/anthropics/financial-services/blob/main/claude-for-msft-365-install/.claude-plugin/plugin.json).
If yours is older, update it:

```bash theme={null}
claude plugin update claude-for-msft-365-install@claude-for-financial-services
```

Then, from inside Claude, run the setup wizard:

```
/claude-for-msft-365-install:setup
```

The wizard walks you through the path you chose:

* **LLM gateway**: collects the gateway URL and token, determines the
  API format, generates the manifest, handles Azure admin consent.
* **Bedrock direct**: creates the IAM OIDC identity provider and role,
  generates the manifest, handles Azure admin consent.
* **Vertex AI direct**: walks through Google OAuth client creation,
  generates the manifest, handles Azure admin consent.
* **Foundry direct**: captures `azure_resource_name` and
  `azure_api_key`, then generates the manifest. For keyless Entra ID
  sign-in, add the parameters described in
  [Foundry direct without an API key](#foundry-direct-without-an-api-key)
  to the generated manifest.

When complete, the add-in is ready for tenant-wide deployment.

> [!NOTE]
>
> Bedrock and Vertex AI paths require Node.js for manifest generation and
> validation. The wizard checks for it and prompts installation if
> missing.

### Available commands

The plugin exposes the following slash commands once installed.

| Command | Function |
| - | - |
| `/claude-for-msft-365-install:setup` | Interactive wizard: provisions cloud resources, handles admin consent, writes manifest. |
| `/claude-for-msft-365-install:manifest` | Generates a customized add-in manifest XML. |
| `/claude-for-msft-365-install:consent` | Generates the Azure admin-consent URL for the add-in's app registration. |
| `/claude-for-msft-365-install:update-user-attrs` | Writes per-user connection values via Microsoft Graph extension attributes. |
| `/claude-for-msft-365-install:bootstrap` | Builds a bootstrap endpoint for per-user MCP servers, skills, and dynamic config. |
| `/claude-for-msft-365-install:debug` | Diagnoses deployment issues: stale config after a manifest update, connection failures, an add-in that does not appear, sign-in or admin-consent loops, and reading the add-in's error paste. |
| `/claude-for-msft-365-install:export-data` | Makes a read-only copy of a user's chat history, skills, connector registrations, and settings before a device is rebuilt. See [Data storage and retention](/docs/office-agents/data-storage). |

Run `/claude-for-msft-365-install:debug` whenever a connection or sign-in
does not behave as expected. It triages from the symptom, reads the "Copy
error details" paste from the connection-failed screen, and explains how
each connection path works, so you can resolve most third-party platform
questions without escalating.

### What the wizard provisions

The setup wizard creates resources in your cloud account based on the
connection path you choose.

| Path | Provisioned resources |
| - | - |
| LLM gateway | None. Collects your gateway URL and token, then generates the manifest. |
| Bedrock direct | IAM OIDC identity provider trusting Microsoft Entra ID tokens, role with `bedrock:InvokeModel` and `bedrock:InvokeModelWithResponseStream` permissions, trust policy scoped to the Claude add-in's application ID. See [Limit who can assume the Bedrock role](#limit-who-can-assume-the-bedrock-role). |
| Vertex AI direct | Walks through creating a Google OAuth client in the GCP Console (not automatable via CLI), enables the Vertex AI API, captures client ID and secret for the manifest. |
| Foundry direct | None. Collects resource name and API key for the manifest. |

### Limit who can assume the Bedrock role

The Bedrock role's trust policy accepts any ID token that Microsoft Entra ID
issues in your tenant for the add-in's application ID. By default,
Microsoft Entra ID makes an application
[available to all users of the tenant](https://learn.microsoft.com/en-us/entra/identity-platform/howto-restrict-your-app-to-a-set-of-users).

The users and groups you choose in
[Deploy to Microsoft 365](#deploy-to-microsoft-365) decide who receives your
manifest. They do not decide who can assume the role. By Microsoft's and AWS's
documentation, any user in the tenant who has the role ARN, which is not a
secret, can invoke Claude models at your AWS account's expense.

The role that the wizard creates grants only the two Bedrock invoke
permissions, so the exposure is model spend, not access to your data.

For an OIDC identity provider, AWS has
[no condition key for group membership](https://docs.aws.amazon.com/IAM/latest/UserGuide/reference_policies_iam-condition-keys.html#condition-keys-wif).
Narrow access in Microsoft Entra ID instead: require assignment on the
enterprise application whose ID the trust policy names. Microsoft Entra ID
then issues tokens for that application only to the users you assign.

Requiring assignment covers every sign-in through the application, not only
Bedrock. With
[Anthropic's Microsoft Entra application](#identify-anthropic%E2%80%99s-microsoft-entra-application),
that includes [per-user configuration](#per-user-configuration), a bootstrap
endpoint, and Claude for Outlook's mailbox features. In Outlook, a user who is
not assigned sees
["Your admin needs to grant you access"](/docs/office-agents/outlook#mailbox-features-are-unavailable).
Assign all of those users before you turn the setting on.

**1. Open the enterprise application**

In the Microsoft Entra admin center, go to Enterprise applications and
search for the application ID in the role's trust policy. For Anthropic's
application, that is `c2995f31-11e7-4882-b7a7-ef9def0a0266`. The
application is listed only after consent.

**2. Confirm admin consent**

Under Permissions, confirm that admin consent is granted for everything
your users need, including
[Microsoft Graph consent](/docs/office-agents/outlook#grant-microsoft-graph-consent)
for Outlook. Once an application requires assignment, Microsoft Entra ID
no longer lets users consent for themselves.

**3. Assign your users**

Under Users and groups, add everyone who uses the add-in. Assigning a
group requires Microsoft Entra ID P1 or P2, and
[members of nested groups are not included](https://learn.microsoft.com/en-us/entra/identity/enterprise-apps/assign-user-or-group-access-portal).

**4. Require assignment**

Under Properties, set "Assignment required?" to Yes and save.

Assignment limits who can get a token, not which roles that user can assume.
If you create several roles for different teams, every assigned user passes
the trust policy of each role that names the application.

#### Limit the role with your own Entra application

If some users of Anthropic's application should not have the role, move
Bedrock to an application that you own. The role is limited only when every
application ID in its trust policy requires assignment, so the last step
matters.

**1. Register the application**

Follow the first three steps of
[Use your own Entra app instead](/docs/office-agents/outlook#use-your-own-entra-app-instead).
The mail and calendar permissions are for Outlook only. Every Office app
needs `User.Read` with admin consent. For Excel, PowerPoint, and Word on
the web, also add the single-page application redirect URI
`https://pivot.claude.ai/msal-redirect.html`.

**2. Add the application in AWS**

Add its application ID to the identity provider's client ID list and to
the trust policy, beside Anthropic's.

**3. Assign users and require assignment**

In Enterprise applications, open your application. Under Users and groups,
add everyone who should have the role. Then, under Properties, set
"Assignment required?" to Yes.
[Limit who can assume the Bedrock role](#limit-who-can-assume-the-bedrock-role)
has each step in full.

**4. Regenerate every manifest that uses Bedrock**

Run the [setup wizard](#run-the-setup-wizard) with `graph_client_id` set
to your application ID, for the Outlook manifest too. Raise the number in
each `<Version>` element and redeploy.

**5. Remove Anthropic's application ID**

After the new manifests reach your users, remove Anthropic's application
ID from the client ID list and from the trust policy.

The add-in logs out any user whose connection still renews through
Anthropic's application, at its next renewal. That user then signs in
again through your application. See
[Change or update your gateway connection](#change-or-update-your-gateway-connection)
for what a log-out deletes.

On a manifest with `graph_client_id`, every Microsoft Entra sign-in moves to
your application:

* **extension attributes**: the ones written for Anthropic's application no
  longer reach the add-in. Configure them on your application, as
  [Per-user configuration](#per-user-configuration) describes.
* **bootstrap endpoint**: the token's audience becomes your application ID,
  or the API that `entra_scope` names if you set it.

### Per-user configuration

If gateway, Bedrock, or Vertex AI connection values vary per user, such
as different gateway URLs, regions, or AWS roles for different teams, run
`/claude-for-msft-365-install:update-user-attrs` after initial setup to
write them as Microsoft Graph extension attributes. Set `entra_sso=1` in
the manifest so that the add-in reads them at sign-in, where they arrive
as claims in the user's ID token.

By default, the add-in signs in through
[Anthropic's Microsoft Entra application](#identify-anthropic%E2%80%99s-microsoft-entra-application),
which passes only these eight keys to the add-in:

* **LLM gateway**: `gateway_url` and `gateway_token`
* **Bedrock direct**: `aws_role_arn` and `aws_region`
* **Vertex AI direct**: `gcp_project_id`, `gcp_region`,
  `google_client_id`, and `google_client_secret`

Two of the eight, `gateway_token` and `google_client_secret`, are
credentials. Read
[Keep credentials out of extension attributes](#keep-credentials-out-of-extension-attributes)
before you write either one.

Deliver every other key, such as the Foundry direct keys or
`disabled_features`, through the manifest. To vary one per user, return
it from a bootstrap endpoint instead.

If the add-in uses
[your own Entra app registration](/docs/office-agents/outlook#use-your-own-entra-app-instead)
through `graph_client_id`, you choose which keys it receives, and
`entra_sso=1` is still required. Configure each one on that application
as a directory extension attribute with an optional ID token claim, which
reaches the add-in as `extn.<key>`, such as `extn.otlp_endpoint`. An
attribute value holds at most 256 characters, so deliver a longer value,
such as most `access_policies` values, through the manifest or a
bootstrap endpoint.

With either application, neither a claim nor a bootstrap response can set
`entra_sso`, `graph_client_id`, `graph_cloud`, `entra_scope`, or
`gateway_auth_source`, so keep them in the manifest. With Anthropic's
application, `bootstrap_url` stays in the manifest too.

At load, the add-in resolves configuration from three sources in order of
precedence: a bootstrap endpoint, Microsoft Entra ID extension
attributes, then manifest parameters. Per-user values override the
manifest defaults, so one deployed manifest can serve teams with
different settings.

![The add-in resolves configuration from a bootstrap endpoint, then Entra ID extension attributes, then manifest parameters.](https://mintcdn.com/claude-ai/ipa6YoLZhjD3jbxx/images/office-agents/architecture/config-discovery.png?fit=max\&auto=format\&n=ipa6YoLZhjD3jbxx\&q=85\&s=aad22fe0515b2a378d20474b03084b60)

Configuration resolution at add-in load: bootstrap, Entra ID attributes, then manifest parameters. With Anthropic's Microsoft Entra application, Entra ID attributes carry only eight connection keys, not every configuration key.

### Keep credentials out of extension attributes

Extension attributes are directory data, not a secret store. Microsoft
states that
[anyone with permissions to read the object can read the extension data](https://learn.microsoft.com/en-us/entra/fundamentals/custom-security-attributes-overview),
and warns against using extensions to store
[account credentials](https://learn.microsoft.com/en-us/graph/extensibility-overview).

By default, member users of a Microsoft Entra tenant can
[read all directory information, with a few exceptions](https://learn.microsoft.com/en-us/entra/fundamentals/users-default-permissions).
A credential that you store on one user is therefore likely readable by that
user's colleagues, and by any application with permission to read the user's
full profile. Whoever reads a gateway token can use your gateway as that user.

Use attributes for values that are not secret, such as URLs, regions, project
IDs, and role ARNs. This applies to your own Entra app registration too: leave
out any key whose value holds a credential, such as `azure_api_key` or an
`otlp_headers` value with a token.

To give each user or team their own credential, choose one of these:

* **Bootstrap endpoint**: set `bootstrap_url` and `entra_sso=1` in the
  manifest, and return `gateway_token`, `google_client_secret`, or another
  credential in the response. Your endpoint validates the Microsoft Entra
  token's signature, issuer, and audience before it answers, so each user
  receives only their own values. This works with Anthropic's
  Microsoft Entra application. Run `/claude-for-msft-365-install:bootstrap`
  to build one.
* **Microsoft Entra token as the gateway credential**: the add-in sends the
  user's own Microsoft Entra access token to your gateway, so there is no
  separate gateway token to store. Run
  `/claude-for-msft-365-install:manifest` for the steps. This option requires:
  * a gateway that validates Microsoft Entra tokens
  * your own Entra app registration
  * the manifest keys `gateway_auth_source=entra`, `entra_sso=1`,
    `graph_client_id`, and `entra_scope`

If an attribute already holds a credential, retire it in this order.

**1. Move to one of the two options**

Set up the bootstrap endpoint or the Microsoft Entra token, and confirm
that users connect through it.

**2. Clear the attribute**

Write a JSON `null` to it.

**3. Replace the credential where it was issued**

A copy that someone read from the attribute then no longer works. A
bootstrap endpoint passes a new `gateway_token` to connected users.

A bootstrap endpoint does not update a Vertex AI connection. Keep the old
`google_client_secret` enabled and return the new one from the endpoint.
Then ask Vertex AI users to
[log out and sign in again](#change-or-update-your-gateway-connection).
Logging out deletes saved Claude for Outlook conversations and writing
style, so tell them that first. Then disable the old secret. The add-in
logs out any user who still holds it when Google refuses it.

### Keep credentials out of the manifest URL query string

Prefer a bootstrap endpoint (`bootstrap_url`) or Entra ID sign-in with
`gateway_auth_source=entra`, so no credential appears in the manifest or
in any URL. If you keep URL configuration, put `gateway_token`,
`azure_api_key`, `google_client_secret`, `otlp_headers`,
`inference_headers`, and `mcp_servers` after `#`, never after `?`:
the browser sends the query string to the server on every load, where
request logs record it, while the fragment stays in the browser. The
add-in warns in the console when one of these keys arrives in the query
string and ignores it there from October 19, 2026.

The following example shows the change. Apply it to both `SourceLocation`
and the `Taskpane.Url` resource, and keep `&` written as `&amp;` in the XML.

```text theme={null}
before: https://pivot.claude.ai/?gateway_url=https://ai-gateway.example.com/v1&amp;gateway_token=sk-gw-xxxxx&amp;m=excel3p-1.0.0.1
after:  https://pivot.claude.ai/?gateway_url=https://ai-gateway.example.com/v1&amp;m=excel3p-1.0.0.1#gateway_token=sk-gw-xxxxx
```

Before you redeploy the manifest from the Microsoft 365 admin center, raise
the number in its `<Version>` element, for example from `1.0.0.1` to
`1.0.0.2`. Microsoft requires a
[higher version number for every manifest change](https://learn.microsoft.com/en-us/office/dev/add-ins/publish/maintain-breaking-changes),
and without one, Office can keep using the old manifest.

### Admin feature controls

The `disabled_features` configuration key turns off individual add-in
features for your users. Set it as a comma-separated manifest parameter to
apply one list org-wide, or return it from a bootstrap endpoint as a JSON
array to vary it per user.

| Slug | Effect |
| - | - |
| `skills.authoring` | Blocks creating, editing, and uploading skills. Running admin-provisioned skills is unaffected. |
| `thumbs` | Blocks response feedback (thumbs up / down and the follow-up prompt). |
| `addin.access` | Kill switch: the add-in refuses to run. |
| `file.upload` | Blocks attaching files to the conversation. |
| `web_search` | Removes the built-in web search and web fetch tools, whose queries are served by Anthropic's search provider, along with the user-facing web search toggle. Code execution is unaffected. |
| `code_execution` | Removes server-side code execution, where Claude runs Python in a sandbox outside the user's device. Attached files stay in the add-in, which reads them there. Web search, and the code Claude runs in the add-in to read and edit the open document, are unaffected. |
| `permission_mode.accept_all_edits` | Keeps users in "Ask before edits": "Accept all edits" and "Skip all permissions" can't be turned on, and users already in either mode go back to "Ask before edits". The add-in keeps the mode saved on the device, and that mode applies again wherever this slug does not: for a user or a file that your setting does not cover, or after you remove the slug. Connector "Always allow" choices and Outlook's "Always allow mailbox search" are unaffected. |
| `permission_mode.dangerously_always_allow` | Removes the "Dangerously always allow" button from approval cards. It switches users to the mode shown as "Skip all permissions"; users already in that mode are moved to "Accept all edits". |
| `mail.delete` | Stops Claude from moving mail to Deleted Items or Junk Email, in every permission mode. In any add-in that has the slug, it also blocks the Microsoft 365 connector's tools that delete mail. Archiving and filing are unaffected. See [Stop Claude from deleting mail](/docs/office-agents/outlook#stop-claude-from-deleting-mail). |
| `auto_open.default_on` | Changes a default and removes no feature. When a user opens Claude in a file, Claude for Excel, PowerPoint, and Word no longer mark that file to reopen Claude automatically. The mark is the `Office.AutoShowTaskpaneWithDocument` setting described under [data storage](/docs/office-agents/data-storage#what-claude-for-m365-stores). Under **Auto-open Claude** in the add-in's settings, a user can turn this back on for their own files with **In files where you've opened Claude**, or for one file with **In this file**. A choice a user has already made with **In files where you've opened Claude** stays in force on their device. Files already marked keep reopening Claude until someone opens the file, turns off **In this file**, and saves it. If a bootstrap endpoint or your own Entra claims also return `disabled_features`, list the slug in every source that does, since each such list replaces the manifest's. You can't set this slug in the [Enterprise Admin Console](/docs/office-agents/admin-console). If you turn off any other feature there, the console's list of turned-off features replaces the manifest's `disabled_features` for members who sign in to your organization, so this slug no longer applies to them. |

Unknown slugs are ignored, so setting a slug from a newer add-in version
on an older deployment is safe.

No slug or other configuration key removes the "Always allow" button, such as
"Always allow FactSet tools", from a connector's approval card. To keep a
connector from your users, leave its server out of `mcp_servers`. If you
manage the add-in from the Enterprise Admin Console,
[withhold the server](/docs/office-agents/admin-console#withhold-an-mcp-server)
there instead.

Disabling `web_search` pairs with the `mcp_servers` key: attach your own
search tool from a server inside your network, and with the built-in
search disabled the model uses the tool you provide. This keeps search
queries on infrastructure you control.

For document-scoped control, such as disabling a feature only on files
carrying certain sensitivity labels, use the `access_policies` key
instead; a statement without a resource behaves exactly like
`disabled_features`. The setup wizard's
`/claude-for-msft-365-install:manifest` and
`/claude-for-msft-365-install:access-policies` commands document both
keys in full.

In `access_policies` statements, identify sensitivity labels with
`mip_label_guid`, not `mip_label_name`. Office for the web, Office for
Mac, and SharePoint can save only the label's ID in a file, so a `deny`
statement that compares a label's name to a value does not block such a
file.

A label ID matches that one label and not its sublabels, so list the ID of
each sublabel you want to cover.

### Skill limits for a bootstrap endpoint

A bootstrap endpoint can return a `skills` array of admin-provisioned
skills. The add-in applies these limits to each response.

| Limit | Value |
| - | - |
| Skills kept | The first 200 skill names, in array order. No setting changes this number. Uploaded and built-in skills don't count toward it. |
| Repeated names | One skill for each name: the last entry with that name, in the position of the first. |
| Skill `url` | HTTPS, no redirects, CORS for `https://pivot.claude.ai`, and 15 seconds for each download, including the time that it waits for a connection. The add-in downloads up to 20 files at a time. |
| Bootstrap call | 10 seconds in total to get the user's Microsoft Entra token, when the add-in uses one, and to receive the response. This limit applies to each bootstrap call, except the call made when the add-in sets up a new connection, for example at first use or after a sign-out. |

If a skill fails to load, the add-in doesn't replace it with a later
skill. To see which skills failed to load, select the + button at the
bottom of the chat pane, and then select Skills. A note at the top of the
list names up to three of those skills and gives the number of any others.
The note leaves out a skill that still has a copy from an earlier load.

If a bootstrap call takes more than 10 seconds when the add-in
loads with an existing connection, the add-in has no admin-provisioned
skills until a later bootstrap call succeeds.

To stay within these limits:

* Put the most important skills first.
* Keep each `description` short. The add-in sends the name and description
  of every skill that it keeps to the model with each request, so long
  descriptions add to its size and cost.
* Give each `url` entry a `sha256`. A pane that holds a copy of the file
  then downloads it again only when its `sha256` changes. Without a
  `sha256`, the pane downloads the file again each time it loads the array,
  which includes each time a user opens a list of skills. See
  [Publish a new or changed skill](#publish-a-new-or-changed-skill).
* Keep skill files small. The add-in holds every skill that it loads in
  memory.
* Serve a long list of skill files over HTTP/2. Over HTTP/1.1, a browser
  opens about six connections to a host, and the other downloads wait for
  one. That wait counts toward the 15 seconds.
* Return a different list for each app. The `X-Claude-User-Agent` header
  on each bootstrap call starts with `claude-word`, `claude-excel`,
  `claude-powerpoint`, or `claude-outlook`.
* Use `url` instead of inline `content` for large skills. Inline content
  is part of the bootstrap response, so it counts toward the 10 seconds.
  The add-in downloads skill URLs after the bootstrap call, and only for
  the skills that it keeps.

If a response holds more than 200 different skill names, a note at the top
of the list under Skills tells the user how many skills the organization
has and that Claude can use only 200 of them.

The add-in also sends the warning log record
`Bootstrap skill count exceeds cap — truncating` to your
[OpenTelemetry collector](/docs/office-agents/opentelemetry) at
`{your_url}/v1/logs`. Your collector might not receive this record for
the bootstrap call made when the add-in sets up a new connection. On that
record, `count` is the number of different skill names in the response,
and `cap` is the limit, 200.

### Publish a new or changed skill

The add-in loads the `skills` array when the pane loads and at each
scheduled bootstrap call before the response expires. It also calls the
bootstrap endpoint when a user does one of these:

* Selects New chat.
* Starts the first message of a chat, by typing it or by selecting a
  suggested prompt.
* Opens a list of skills in any chat: types `/` at the start of a word in the
  chat input, or selects the + button at the bottom of the chat pane and then
  selects Skills.

At New chat and at a first message, that extra call happens at most once every
30 seconds in each open pane, counted from the last time the pane read the
skills. When a user opens a list of skills, the add-in always calls, unless an
earlier call still waits for its answer or the skills are still loading. So a
pane has one of these calls open at a time, and it ends a call that has no
answer after 10 seconds. Nothing else limits how many of these calls a pane
makes in a minute. A `/` typed while Claude is replying calls when the reply
ends.

The add-in retries a call up to three times if the endpoint can't be reached
or answers with a 5xx, 408, 425, or 429 status. Skill file downloads aren't
retried. From the response, the add-in uses only the `skills` array. It
doesn't apply a token or any other setting, so keep tokens from earlier calls
valid until they expire.

After that call, the add-in loads the array again if an entry might have
changed.

| Skill entry | Counts as changed when |
| - | - |
| With `sha256` | The `sha256`, `name`, or `description` differs. A different `url` alone doesn't count. |
| Inline `content`, no `sha256` | The `content`, `name`, or `description` differs. |
| `url`, no `sha256` | Always. The add-in can't tell whether the file changed. |

An added, removed, or reordered entry also counts as a change, and so does
an entry that failed to load the last time. For entries past the limit of
200, only a change in their number counts.

When the add-in loads the array again, it downloads the `url` of each skill
within the limit of 200, except for these entries:

* An entry with inline `content`.
* An entry whose `sha256` is the same as when the pane last loaded that
  skill. The pane keeps its copy.

The add-in does this at each scheduled bootstrap call too. When the pane
loads, it holds no copies, so it downloads the `url` of each skill within
the limit of 200.

To avoid downloads of files that haven't changed, give each `url` entry a
`sha256`: the SHA-256 of the file, as 64 hexadecimal characters. Update the
`sha256` whenever the file changes. The add-in refuses a downloaded file that
doesn't match it.

If you change or remove a file and leave its `sha256` as it was, panes that
already hold the skill don't notice. Each keeps the copy that matched the
`sha256`, and sends no warning log record, until the pane loads again.

The load runs in the background and a chat never waits for it:

* A message sent before the load ends goes without the new skill. A message
  sent after the load ends has it.
* The skills of a load become available together, when its last download
  ends.
* If the call fails or takes more than 10 seconds, the add-in keeps the
  skills that it has.
* A skill that fails to load keeps the copy the pane already had, until a later
  load of that skill succeeds. The copy is held only in memory: if the pane
  reloads while the file still fails, the skill is missing until it loads.
* A list of skills that is open when the load ends shows the new skill.

For each skill that fails to load, the add-in sends the warning log record
`Bootstrap skill failed to load` to your
[OpenTelemetry collector](/docs/office-agents/opentelemetry). The record doesn't
name the skill. Earlier versions of the add-in sent the error's text in the
record's `reason`. The `reason` is now one of these values. In this table, the
file is the downloaded file or the decoded bytes of the entry's `content`.

| `reason` | Meaning |
| - | - |
| `TimeoutError`, `AbortError` | The download took more than 15 seconds. |
| `http_error` | The file's server returned an error status, which `http_status` holds. |
| `TypeError` | Usually, the browser gave the add-in no response or only part of one: the network blocks the host, the CORS headers are missing, or the server redirects. |
| `url_refused` | The `url` is not a valid HTTPS URL. |
| `sha256_mismatch` | The file does not match the entry's `sha256`. |
| `sha256_malformed` | The entry's `sha256` is not 64 hexadecimal characters. |
| `invalid zip` | The file starts like a zip file, and the add-in can't read it as one. |
| `no SKILL.md` | The file is empty, or it is a zip file whose `SKILL.md` is missing or empty. The add-in looks for `SKILL.md` at the top of the zip file, or in a single folder that holds everything in the zip file. |
| `spec has neither content nor url` | The entry's `content` and `url` are both missing or empty. |
| `other_error` | Any other failure, such as `content` that isn't valid base64. `exception.type` holds the error's name. |

To remove every skill, return an empty `skills` array. If a response has
no `skills` key, the add-in keeps the skills that it has.

Serve the bootstrap response with `Cache-Control: no-store`, so that no
cache between the add-in and the endpoint answers with an older copy. A
response with `Last-Modified` and no `Cache-Control` can be stored too.

### Deploy to Outlook

Outlook requires a separate manifest file from Excel, PowerPoint, and
Word. Microsoft uses a different add-in schema for mail applications, so
the two cannot be combined into one file. When you tell the setup wizard
you are deploying to Outlook, it generates a second file named
`manifest-outlook.xml` alongside `manifest.xml`. Upload each file as its
own custom app in the steps below.

Claude for Outlook reads mail and calendar data through Microsoft Graph,
which requires a one-time tenant-wide grant from a Global Administrator or a
Cloud Application Administrator, regardless of which platform serves the model. Complete the
[Microsoft Graph admin consent](/docs/office-agents/outlook#grant-microsoft-graph-consent)
step before deployment so users are not prompted individually. The Graph
token stays in the user's Outlook client and is never sent to your
gateway or to Anthropic.

If your organization's policy does not permit consenting to a third-party
multi-tenant application, register your own single-tenant Entra
application with the same delegated Graph permissions and provide its
client ID to the setup wizard as `graph_client_id`. See
[Use your own Entra app instead](/docs/office-agents/outlook#use-your-own-entra-app-instead).

> [!NOTE]
>
> Claude for Outlook on third-party platforms supports Claude Opus 4.7 and
> later and Claude Sonnet 5 and later. Earlier model generations are not
> available on the Outlook surface. If your connection doesn't offer one of
> these models under an ID that Outlook accepts, messages in Outlook can fail.
> See
> [Outlook messages fail or the model menu is missing](#outlook-messages-fail-or-the-model-menu-is-missing).

### Deploy to Microsoft 365

After the wizard generates your manifest files:

**1. Upload the manifest**

Open the Microsoft 365 Admin Center and go to Settings, Integrated
apps, Upload custom apps. Select "Office Add-in" as the app type,
then upload the `manifest.xml` file. If you are deploying Outlook,
repeat this step with `manifest-outlook.xml` as a second custom app.

**2. Choose who gets the add-in**

If all users share the same configuration, select "Entire
organization". If you wrote per-user attributes, assign to "Specific
users/groups" matching exactly who was configured. Others would open
the add-in with no configuration. For Bedrock direct, this choice does
not limit who can use the AWS role. See
[Limit who can assume the Bedrock role](#limit-who-can-assume-the-bedrock-role).

**3. Finish deployment**

Accept permissions and finish deployment.

The add-in can take up to 72 hours to appear for the users you assigned, and
they may need to restart Excel, PowerPoint, Word, or Outlook to see it. It
appears under Tools, Add-ins on Mac or Home, Add-ins on Windows in Excel,
PowerPoint, and Word once deployed. In Outlook it appears in the message
ribbon when an email is open.

Custom manifest deployment is where most issues surface: the add-in does
not appear, users see old configuration after an update, or sign-in
fails. Run `/claude-for-msft-365-install:debug` to diagnose these, or to
sideload and validate a manifest locally before a tenant-wide upload.

> [!NOTE]
>
> Start with a pilot group to confirm functionality, then widen
> assignment. You can change assignment later without redeploying. If the
> [enterprise application requires assignment](#limit-who-can-assume-the-bedrock-role),
> assign the new users there too.

## Manage the add-in from the Enterprise Admin Console

If you manage Claude Desktop from the
[Enterprise Admin Console](/docs/third-party/claude-desktop/admin-console), you
can manage Claude for Microsoft 365 there too. For the requirements and the
steps for admins and members, see
[Manage Claude for Microsoft 365 from the Enterprise Admin Console](/docs/office-agents/admin-console).

## Connection instructions for end users

### LLM gateway

**1. Open the add-in**

Open Excel, PowerPoint, Word, or Outlook and launch the Claude add-in.

**2. Select your connection mode**

On the sign-in screen, select "Cloud provider or gateway". Then
choose your connection: Gateway, Vertex, Bedrock, or Azure. Contact
your IT team for connection details if you're unsure which one to
select.

**3. Enter your credentials**

For Gateway, enter the gateway URL (HTTPS base URL of your LLM
proxy, for example
`https://llm-gateway.example.com`) and the API token your IT team
provided. By default the add-in sends the token in the `x-api-key`
header with every request. If your admin set
`gateway_auth_header: authorization` in the manifest, the add-in
sends `Authorization: Bearer <token>` instead.

**4. Connect**

The add-in checks the connection by sending a test request to the
gateway. On success, you see the main add-in experience.

Your credentials are stored locally in your browser's localStorage
within the add-in's sandboxed iframe and are not synced to Anthropic's
servers. Because the Office add-in runs in a sandboxed iframe within
Microsoft applications, it cannot use your OS keychain the way Claude
Code does. Only enter gateway-issued tokens, not raw cloud-provider
credentials.

In this path, every request travels from the add-in to your gateway,
which forwards it to the provider you configured.

![Requests flow from the add-in to your LLM gateway, which forwards them to the configured model provider.](https://mintcdn.com/claude-ai/ipa6YoLZhjD3jbxx/images/office-agents/architecture/gateway.png?fit=max\&auto=format\&n=ipa6YoLZhjD3jbxx\&q=85\&s=976e2b8375a78a9f4c8996378ae20970)

LLM gateway request flow: the add-in calls your gateway, which routes to your chosen provider.

### Bedrock, Vertex AI, or Foundry direct

**1. Open the add-in**

Open Excel, PowerPoint, Word, or Outlook and launch the Claude add-in.

**2. Authenticate**

For Bedrock, sign in with your
Microsoft work account. The add-in uses your Entra ID token to
assume the AWS role your admin
configured, so no separate AWS credentials are needed.
For Vertex AI, sign in with the Google account your admin authorized
via the Google OAuth client created during setup.
For Foundry, the add-in connects automatically if your admin
pre-filled the Azure resource name and API key. If your admin enabled
keyless sign-in, the add-in uses your Microsoft work account and no
key is involved. Otherwise, enter the values your IT team provided
and select Connect.

**3. Start working**

The add-in reads the configuration your admin provisioned and
connects to Bedrock, Vertex AI, or Foundry directly.

If you see an error at sign-in, confirm with your IT team that your
account is in the group assigned to the add-in and, if your organization
requires it, assigned to the add-in's enterprise application in
Microsoft Entra ID.

In a direct connection, the add-in authenticates with your identity
provider and calls the model provider without an intermediary gateway.
The flow differs by provider.

Bedrock direct uses your Microsoft Entra ID token to assume an AWS role,
then calls Amazon Bedrock.

![The add-in uses a Microsoft Entra ID token to assume an AWS role and call Amazon Bedrock directly.](https://mintcdn.com/claude-ai/ipa6YoLZhjD3jbxx/images/office-agents/architecture/bedrock-direct.png?fit=max\&auto=format\&n=ipa6YoLZhjD3jbxx\&q=85\&s=bbe758f1aa98dd9107b70e64ee8f61e9)

Bedrock direct flow: the add-in exchanges an Entra ID token for an AWS role, then calls Bedrock.

Vertex AI direct authenticates through Google OAuth, then calls Vertex
AI.

![The add-in authenticates through Google OAuth and calls Google Cloud Vertex AI directly.](https://mintcdn.com/claude-ai/ipa6YoLZhjD3jbxx/images/office-agents/architecture/vertex-direct.png?fit=max\&auto=format\&n=ipa6YoLZhjD3jbxx\&q=85\&s=8a4e18c03443de0a47988c1c0a836656)

Vertex AI direct flow: the add-in authenticates with Google OAuth, then calls Vertex AI.

### Foundry direct without an API key

Instead of a shared resource key, each user can authenticate to your
Foundry resource with their own Microsoft Entra ID token. The add-in
acquires the token through Nested App Authentication inside Office,
sends it to `<resource>.services.ai.azure.com` as `Authorization: Bearer`,
renews it silently before it expires, and re-authenticates once if Azure
rejects a token early. No key is embedded in the manifest, and for a user who
connects this way, no key is stored on the device.

This uses the same Entra app registration that Claude Desktop's
in-app Foundry sign-in uses (`inferenceFoundryClientId`), with the add-in's
redirect URI added. Set up:

1. In your Entra app registration, add the **Azure Cognitive Services**
   delegated permission `user_impersonation` and grant admin consent.
   Register the add-in's redirect URI as described in
   [Use your own Entra app instead](/docs/office-agents/outlook#use-your-own-entra-app-instead).
2. Grant the users or groups who will sign in the **Cognitive Services
   User** role on the Foundry resource. The add-in uses this role only to
   send requests to your Claude deployments, but the role gives these users
   more than that in Azure: they can also list the resource's API keys and
   use every other data action on the resource, such as reading agent
   threads and messages or reading connection credentials. An API key gives
   full access to the resource. Review
   [the Cognitive Services User entry in Microsoft's list of built-in AI roles](https://learn.microsoft.com/en-us/azure/role-based-access-control/built-in-roles/ai-machine-learning)
   before you assign it.
3. Put these parameters in the manifest URL (no `azure_api_key`):

| Parameter | Value |
| - | - |
| `azure_resource_name` | Your Foundry resource name. |
| `entra_sso` | `1` |
| `graph_client_id` | The application (client) ID of your Entra app registration. |
| `entra_scope` | `https://cognitiveservices.azure.com/.default` |
| `gateway_auth_source` | `entra` |

When `gateway_auth_source=entra` is set, the add-in ignores any
`azure_api_key` it receives: the administrator chose keyless sign-in.
Each user sees a Microsoft sign-in prompt if silent sign-in is not
available. On a first sign-in, the add-in then connects automatically.

A user who connected with the API key before you made this change keeps that
connection, and the add-in keeps sending the stored key, until the user logs
out. Move those users to keyless sign-in in this order.

**1. Deploy the updated manifest**

Wait until it reaches those users.

**2. Ask them to log out and sign in again**

Logging out deletes saved Claude for Outlook conversations and writing
style, so tell them that first. See
[Change or update your gateway connection](#change-or-update-your-gateway-connection).

**3. Regenerate the key**

Use Azure Portal, Keys and Endpoint, so that a stored copy no longer works.

### Route Foundry direct through your own gateway

If your organization reaches Microsoft Foundry through a gateway or proxy
it operates, such as Azure API Management, set `azure_base_url` to that
gateway's base URL, path included. The add-in then sends every Foundry
request to `<azure_base_url>/v1/messages` instead of
`https://<resource>.services.ai.azure.com/anthropic/v1/messages`, with
the same credential and headers it would send to the resource: the API
key as `x-api-key`, or each user's Microsoft Entra ID token as
`Authorization: Bearer` with keyless sign-in. `azure_resource_name` is
still required and names the resource behind the gateway.

Use the same value you would set as Claude Code's
`ANTHROPIC_FOUNDRY_BASE_URL`. The URL must use HTTPS. Because the add-in
calls the gateway from the browser, the gateway must meet the
[CORS requirements](#cors-requirements), and your network must allow its
domain as listed in the [network allowlist](#network-allowlist). On this
path the add-in also sends the `anthropic-beta` header, and with keyless
sign-in the `authorization` header, so the gateway's CORS preflight must
allow both and the gateway must forward `anthropic-beta` to Foundry.

Users who connected before you set `azure_base_url` keep their direct
connection until they log out and sign in again, as described in
[Change or update your gateway connection](#change-or-update-your-gateway-connection).
Until the setup wizard accepts this key, add `azure_base_url` to the
generated manifest URL by hand, or deliver it per user through a bootstrap
endpoint.

The following manifest parameters configure this path.

| Parameter | Value |
| - | - |
| `azure_resource_name` | Your Foundry resource name. |
| `azure_base_url` | The gateway base URL, for example `https://ai-gateway.example.com/foundry/anthropic`. |
| `azure_api_key` | The key the gateway expects as `x-api-key`. Omit it with keyless sign-in. |

### Route Vertex AI direct through your own gateway

If your organization reaches Vertex AI through a gateway or proxy it
operates, set `gcp_base_url` to that gateway's base URL, API version
included. Each user still signs in with Google, and the add-in keeps the
Vertex AI request format, but it sends every request to
`<gcp_base_url>/projects/<project>/locations/<region>/publishers/anthropic/models/<model>:rawPredict`,
or `:streamRawPredict` for streaming responses, instead of
`https://<region>-aiplatform.googleapis.com/v1/...`, with the user's
Google access token as `Authorization: Bearer`. Google sign-in and token
refresh still go to `accounts.google.com` and `oauth2.googleapis.com`.
`gcp_project_id`, `google_client_id`, and `google_client_secret` are
still required, and `gcp_region` still names the region in the request
path.

Use the same value you would set as Claude Code's
`ANTHROPIC_VERTEX_BASE_URL`. The URL must use HTTPS. Because the add-in
calls the gateway from the browser, the gateway must meet the
[CORS requirements](#cors-requirements), and your network must allow its
domain as listed in the [network allowlist](#network-allowlist). On this
path the add-in sends the same headers it sends to Vertex AI:
`authorization`, `content-type`, `accept`, and `user-agent`. The token
the gateway receives is the user's Google OAuth token with the
`cloud-platform` scope, so the gateway should forward it to Vertex AI
and not store it.

Users who connected before you set `gcp_base_url` keep their direct
connection until they log out and sign in again, as described in
[Change or update your gateway connection](#change-or-update-your-gateway-connection).
Until the setup wizard accepts this key, add `gcp_base_url` to the
generated manifest URL by hand, or deliver it per user through a bootstrap
endpoint.

| Parameter | Value |
| - | - |
| `gcp_project_id` | Your Google Cloud project ID. |
| `gcp_region` | The Vertex AI region, or `global`. |
| `gcp_base_url` | The gateway base URL, for example `https://ai-gateway.example.com/vertex/v1`. |

### Change or update your gateway connection

If your gateway API token expires or your IT team provides a new URL, log
out and sign in again with your new credentials. This applies to LLM
gateway, Bedrock, Vertex AI, and Foundry direct connections alike. A bootstrap
endpoint can change some details with no log-out: the token or URL of an LLM
gateway connection, and the API key of a Foundry connection to the same
resource.

Logging out deletes saved Claude for Outlook conversations, your writing
style, and what Claude has learned about your writing, for every account
that has used Claude on the device. It does this whether you log out in
Outlook or in another Office app that shares its storage. The add-in asks
you to confirm first, and deleted data can't be recovered. See
[Outlook data deleted when a sign-in ends](/docs/office-agents/data-storage#outlook-data-deleted-when-a-sign-in-ends).

Conversations in Excel, PowerPoint, and Word aren't deleted. If you sign in
with a different gateway URL, Foundry resource, Google Cloud project, or AWS
account, they stop appearing in chat history until you sign in with the
earlier details again. The same happens when your IT team adds or removes a
gateway in front of Foundry or Vertex AI.

When a bootstrap endpoint delivers a new LLM gateway URL, the change deletes
nothing, but conversations in every app, including Outlook, stop appearing in
chat history until the URL changes back.

In each of these cases, the conversations that stop appearing still count
toward the 50 that each app keeps, so the oldest are deleted as new ones are
saved. See [Data retention](/docs/office-agents/data-storage#data-retention).

Logging out also removes the stored token or key and connector sign-ins, and
it can sign out other Claude panes on the same device. See
[Sign-in and credentials](/docs/office-agents/data-storage#sign-in-and-credentials).

To log out, select More options, then Logout.

## Gateway requirements for IT teams

The Office add-ins support the same three API formats as Claude Code.
Set `gateway_api_format` in your add-in manifest to specify which format
your gateway uses.

### CORS requirements

The add-in's taskpane loads from `https://pivot.claude.ai`. Every
request to your gateway is cross-origin, and the browser silently
discards responses lacking CORS headers.

Your gateway must return `Access-Control-Allow-Origin: https://pivot.claude.ai`
(or `*`) on every response: GET, POST, OPTIONS, and all error responses.
Setting it only on the OPTIONS preflight is insufficient. For the
preflight, return `Access-Control-Allow-Headers` listing the request
headers the add-in sends, such as
`x-api-key, authorization, content-type, anthropic-version`. The `*`
wildcard does not cover the `Authorization` header per the Fetch
specification, so list it explicitly if you set
`gateway_auth_header: authorization`.

### Required endpoints

The endpoints your gateway must expose depend on which API format it
speaks.

**`gateway_api_format: anthropic` (default):**

| Endpoint | Description |
| - | - |
| `POST /v1/messages` | Send messages to Claude; supports both streaming and non-streaming responses. |
| `GET /v1/models` | List available models. |

**`gateway_api_format: bedrock`:**

| Endpoint | Description |
| - | - |
| `POST /model/{model-id}/invoke` | Send message and receive complete response. |
| `POST /model/{model-id}/invoke-with-response-stream` | Send message and receive streaming response. |

Native Bedrock `InvokeModel` pass-through. `gateway_url` must point at
the pass-through prefix, for example `https://litellm.example.com/bedrock`.

**`gateway_api_format: vertex`:**

| Endpoint | Description |
| - | - |
| `POST /projects/{project}/locations/{region}/publishers/anthropic/models/{model-id}:rawPredict` | Send message and receive complete response. |
| `POST /projects/{project}/locations/{region}/publishers/anthropic/models/{model-id}:streamRawPredict` | Send message and receive streaming response. |

Native Vertex pass-through. `gateway_url` must include the API-version
segment, for example `https://litellm.example.com/vertex_ai/v1`. Also
requires `gcp_project_id` and `gcp_region` so the add-in can build the
path.

The add-in calls only the endpoints listed for your format. If your gateway
also forwards other paths, such as the Anthropic API's file and batch
endpoints, a user's gateway token can call them with the gateway's provider
credential.

To limit what a user's token can reach, give the gateway a provider
credential from a workspace, account, or project that you use only for this
gateway. Also expose only the listed endpoints to users' tokens. Match each
endpoint's full path, including the part of `gateway_url` before it, such
as `/bedrock`. Only the parts in braces vary. A route that matches only
the start of a path, such as `/v1/messages`, also forwards the paths
beneath it, such as `/v1/messages/batches`. Keep answering the browser's
`OPTIONS` preflight request on each of those paths, as the
[CORS requirements](#cors-requirements) describe. The browser sends it
without the token.

### Required header

For `anthropic` format, the gateway must forward the `anthropic-version`
request header to the upstream provider.

For `bedrock` and `vertex` formats, the SDK places `anthropic_version`
in the request body instead. The gateway must preserve it there.

Failure to forward the header or preserve the body field may result in
reduced functionality or prevent the add-in from working.

### Authorization header

The add-in can send your gateway's authorization token in either the
`x-api-key` header or the `Authorization` header. The default is
`x-api-key`. To switch to `Authorization: Bearer`, set
`gateway_auth_header: authorization` in the manifest.

### Model discovery

For gateways using `gateway_api_format: anthropic`, the add-in discovers
available Claude models via `GET /v1/models` at sign-in and each time the
pane loads. Outlook offers only the listed models that it supports. See
[Outlook messages fail or the model menu is missing](#outlook-messages-fail-or-the-model-menu-is-missing)
for the model IDs that Outlook accepts.

If the response lists no Claude models, or the gateway refuses or doesn't
answer test requests to the listed models, the add-in usually prompts the
user for a model ID at sign-in. If a test request fails for a reason that
applies to the whole account, such as a 401 status, a budget limit, or a
server error, and no listed model works, sign-in stops with an error. If
`GET /v1/models` itself fails, sign-in stops with an error and the user
can't enter a model ID.

For `gateway_api_format: bedrock` and `gateway_api_format: vertex`, the
add-in uses a built-in model list and sends test requests until one model
responds, rather than calling `GET /v1/models`.

### Differences from Claude Code gateway setup

If your team already runs Claude Code through a gateway, the table
below summarizes how the Office add-in setup differs.

| Aspect | Claude Code | Office add-ins |
| - | - | - |
| Credential storage | OS keychain or environment variables | Browser localStorage (sandboxed iframe) |
| Auth configuration | Environment variables, settings file, helper scripts | Manual entry in add-in UI (gateway), Entra ID (Bedrock, keyless Foundry, Entra gateways managed from the Enterprise Admin Console), Google OAuth (Vertex AI), or Azure API key (Foundry) |
| Token refresh | Supports helper scripts for rotation | Automatic via a bootstrap endpoint (gateway), Entra ID (Bedrock, keyless Foundry, Entra gateways managed from the Enterprise Admin Console), or Google OAuth (Vertex AI); gateway tokens entered manually in the add-in UI require signing out and back in when they rotate |
| Custom model names | Configurable via environment variables | With `gateway_api_format: anthropic`, taken from your gateway's model list |

When gateway configuration comes from a bootstrap endpoint, the add-in
keeps the token current without user action. It calls the bootstrap
endpoint again about five minutes before the expiry declared in the
bootstrap response and applies the returned token to the running session.
If that call fails, the add-in tries again after about a minute, then at
growing intervals of up to 90 minutes, until a call succeeds.
Meanwhile, it also calls the endpoint before each message that a user
sends, at most once every 30 seconds.
If the gateway rejects a request as unauthorized before that expiry, the
add-in calls the bootstrap endpoint once and retries the request if the
token changed.

Gateway tokens entered manually in the add-in UI do not refresh
automatically. When one rotates, sign out and sign in again with the new
token, as described in
[Change or update your gateway connection](#change-or-update-your-gateway-connection).
Signing out deletes saved Claude for Outlook conversations. A bootstrap
endpoint keeps the token current, so users don't have to sign out.

## Connector requirements for IT teams

Connectors on a third-party platform are the remote MCP servers you list
in the `mcp_servers` configuration key or in the
[Enterprise Admin Console](/docs/office-agents/admin-console). The add-in calls
each server directly from the user's machine, with no Anthropic service in
between, so the server has to accept requests from a browser.

### List a server in `mcp_servers`

`mcp_servers` is a JSON array with one entry for each server. Set it in the
manifest to give everyone the same list, or return it from a bootstrap
endpoint to vary the list by user. In the manifest URL, URL-encode the JSON
and put it after `#`. See
[Keep credentials out of the manifest URL query string](#keep-credentials-out-of-the-manifest-url-query-string).

| Field | Required | Description |
| - | - | - |
| `url` | Yes | The server's MCP endpoint, as an `https` URL. The add-in sends every MCP request to it as a `POST`. |
| `label` | No | The name shown in the "Connectors" menu. Defaults to the URL's host and path. |
| `headers` | No | Header names and values sent with every MCP request to the server, such as a static API key. |
| `discover` | No | Whether users sign in to the server with OAuth. Defaults to `false` when the entry has `headers` and to `true` when it doesn't. |

The following example lists one server of each kind: OAuth sign-in, a static
header, and no authentication.

```json theme={null}
[
  { "url": "https://mcp.example.com/mcp", "label": "Research" },
  {
    "url": "https://tools.example.com/mcp",
    "label": "Internal tools",
    "headers": { "X-Api-Key": "sk-tools-xxxxx" }
  },
  { "url": "https://docs.example.com/mcp", "label": "Public docs", "discover": false }
]
```

### Choose whether users sign in

The `discover` field decides what the add-in does with a server when it
loads.

* **`discover: true`**: the server appears in the "Connectors" menu with a
  "Connect" button, and the add-in sends it nothing until the user selects
  that button. Once the user has signed in, the add-in adds
  `Authorization: Bearer` with the user's token to every request, along with
  any `headers` you set. While it holds that token, it connects each time it
  loads.
* **`discover: false`**: the add-in connects as soon as it loads, with only
  the `headers` you set. Users see no "Connect" button. If the connection
  fails, the menu shows "Connection failed" and a retry button.

Set `"discover": false` on a server that needs no authentication. Such an
entry has no `headers`, so without the field the add-in offers a sign-in
that the server can't complete.

After you change `discover`, an add-in that is already running can keep
showing the old "Connect" button until it reloads. Ask users to restart
Excel, PowerPoint, Word, or Outlook, or to reload the page in Office on the
web.

A server that comes from the Enterprise Admin Console has no `discover`
field. With no headers, it always offers a sign-in. With headers and no
OAuth setting, it connects as soon as the add-in loads. See
[Check which MCP servers the add-in uses](/docs/office-agents/admin-console#check-which-mcp-servers-the-add-in-uses)
for the console servers that don't appear in the "Connectors" menu.

### OAuth sign-in requirements

For every server that offers "Connect", whether you list it in
`mcp_servers` or in the Enterprise Admin Console, the add-in runs the OAuth
2.0 authorization-code grant with PKCE from the browser. The server and its
authorization server must meet all of these requirements:

* **Metadata**: the server names its authorization server in OAuth
  protected-resource metadata, as in RFC 9728, or serves
  authorization-server metadata, as in RFC 8414, at
  `/.well-known/oauth-authorization-server` on its own origin. The add-in
  uses protected-resource metadata only if its `resource` is on the MCP
  server's origin, at the server's path or a parent of that path. It reads
  the first entry of `authorization_servers` and no other.
* **One origin**: `issuer`, `authorization_endpoint`, `token_endpoint`, and
  `registration_endpoint` all share the authorization server's scheme,
  host, and port. When the MCP server serves the metadata itself, that
  origin is the MCP server's own. The add-in refuses metadata that sends
  any of them to another origin.
* **HTTPS**: the authorization server uses `https`.
* **Open registration**: the metadata includes a `registration_endpoint`
  that accepts dynamic client registration, as in RFC 7591, for a public
  client with no secret. `mcp_servers` has no field for a client ID that
  you registered in advance. For a server in `mcp_servers` without open
  registration, set a static credential in `headers` instead.
* **Redirect URI**: the authorization server accepts
  `https://pivot.claude.ai/auth/gateway-callback`. See
  [Why sign-in redirects through pivot.claude.ai](#why-sign-in-redirects-through-pivot-claude-ai).
* **Resource parameter**: when the add-in uses protected-resource metadata,
  it sends that metadata's `resource` value as the `resource` parameter, as
  in RFC 8707, on its authorization and token requests. The authorization
  server accepts that parameter.
* **CORS**: the authorization server meets the
  [CORS requirements for connectors](#cors-requirements-for-connectors).

The authorization server can be on a different origin from the MCP server,
such as your identity provider's, if the MCP server names it in
protected-resource metadata. It has to meet each of these requirements, open
registration included. It also has to serve its own metadata, as in RFC 8414
or OpenID Connect Discovery, with an `issuer` that matches the entry in
`authorization_servers`.

To sign users in through an identity provider that doesn't meet these
requirements, run your own authorization server that does, on the MCP
server's origin or on a separate origin. If the MCP server publishes
protected-resource metadata, that metadata must name this authorization
server. The add-in opens the server's authorization endpoint in the user's
browser, and the endpoint can redirect users to your identity provider. Your
authorization server then sends the browser to the redirect URI and issues
the tokens.

### CORS requirements for connectors

Every request to a connector comes from `https://pivot.claude.ai`, so the
browser discards any response that lacks CORS headers. A server can work
in Claude Desktop or Claude Code, which don't enforce CORS, and still fail
in the add-in.

The MCP server must do all of the following:

* Return `Access-Control-Allow-Origin: https://pivot.claude.ai` or `*` on
  every response, including errors. Without it, the add-in can't tell a
  `401` from a network failure.
* Answer the `OPTIONS` preflight with a 2xx status without asking for
  credentials.
* List in `Access-Control-Allow-Headers` each request header in the
  following table that applies to the server.
* If it assigns session IDs, return
  `Access-Control-Expose-Headers: Mcp-Session-Id` so that the add-in can
  read the ID and send it back.

| Request header | When the add-in sends it |
| - | - |
| `content-type` | Always |
| `mcp-protocol-version` | Always |
| `mcp-session-id` | After the server returns a session ID |
| `authorization` | After an OAuth sign-in, or when you set it in `headers` |
| Each name in the entry's `headers` | Always |

`Authorization` and `WWW-Authenticate` have extra rules:

* **`Authorization`**: in `Access-Control-Allow-Headers`, the `*` wildcard
  doesn't cover this header per the Fetch specification. List it explicitly
  if the server receives it.
* **`WWW-Authenticate`**: a server that names its protected-resource metadata
  only in this header of a `401`, and not at a well-known path, must also
  list the header in `Access-Control-Expose-Headers`. The address in the
  header must be on the MCP server's own origin, or the add-in ignores it.

For a server that users sign in to, the authorization server needs CORS
too:

* **Metadata and token endpoints**: return `Access-Control-Allow-Origin`.
  The browser sends no preflight for these requests.
* **Registration endpoint**: return `Access-Control-Allow-Origin`, answer
  the preflight, and allow `content-type`. If the endpoint is on the MCP
  server's own origin, also allow each name in the entry's `headers`.

### Test the CORS preflight for a connector

To check how a server answers the browser's CORS preflight, send one from
your terminal. The following command asks for the two headers that the
add-in sends to every server. In `Access-Control-Request-Headers`, add each
other header from the table in
[CORS requirements for connectors](#cors-requirements-for-connectors) that
applies to the server.

```bash theme={null}
curl -si -X OPTIONS https://mcp.example.com/mcp -H "Origin: https://pivot.claude.ai" -H "Access-Control-Request-Method: POST" -H "Access-Control-Request-Headers: content-type,mcp-protocol-version"
```

The response needs all of the following:

* A 2xx status
* `Access-Control-Allow-Origin` set to `https://pivot.claude.ai` or `*`
* An `Access-Control-Allow-Headers` value that covers every name you sent

This command checks the preflight only. The responses to the `POST`
requests need their own CORS headers.

### Microsoft 365 connector

The Microsoft 365 connector that Anthropic hosts at
`microsoft365.mcp.claude.com` isn't supported in the add-ins on a
third-party platform. If you list it in `mcp_servers`, users can't connect
to it, and no setting on your side changes that.

Leave the connector out of `mcp_servers`. Removing it doesn't affect Claude
Desktop, which reads its own `managedMcpServers` key. See
[Connect to Microsoft 365](/docs/third-party/claude-desktop/connectors-m365).
The add-ins skip the Microsoft 365 entries that the Enterprise Admin Console
sets up for Claude Desktop, so they don't appear in the "Connectors" menu.

To sign users in to your own MCP server through Microsoft Entra ID, run an
authorization server that meets the
[OAuth sign-in requirements](#oauth-sign-in-requirements) and redirects
users to Entra ID. Entra ID doesn't offer dynamic client registration, so
the MCP server can't name Entra ID itself as its authorization server.

## Example gateway configuration with LiteLLM

> [!WARNING]
>
> LiteLLM PyPI versions 1.82.7, 1.82.8, and 1.107.0 contained
> credential-stealing malware. Don't install these versions. For part of
> October 21, 2026, LiteLLM's Docker images tagged `v1.107.0`, `latest`,
> `main-latest`, and `main-stable` also pointed to a compromised image. If
> you installed one of these versions, or pulled or started one of those
> images that day, treat that system as compromised.
> Before you run anything else on it, follow LiteLLM's steps for the
> [March 2026 incident](https://docs.litellm.ai/blog/security-update-march-2026)
> or the
> [October 2026 incident](https://docs.litellm.ai/blog/security-incident-oct-21-2026),
> which include rotating every credential the system could reach.

LiteLLM is a third-party proxy service. Anthropic does not endorse,
maintain, or audit LiteLLM's security or functionality. This section is
informational and may become outdated. Use at your own discretion.

The example configurations below route Office add-in requests through
LiteLLM to Anthropic, Bedrock, Vertex AI, or Azure.

Each configuration reads a master key from the `LITELLM_MASTER_KEY`
environment variable, so set it before you start the proxy. A LiteLLM proxy
with no master key accepts every request without authentication.

Before users connect, secure the gateway:

* **Version**: run a current stable LiteLLM release, pinned to an exact
  version or image digest instead of `latest`, and upgrade when LiteLLM
  publishes a security fix. Older releases have known flaws, including ones
  that let callers run commands on the gateway host.
* **Master key**: generate a long random value that starts with `sk-`,
  keep it in your secret manager, and give it to administrators only.
  Anyone who holds it has full admin access to the proxy.
* **User tokens**: create a
  [virtual key](https://docs.litellm.ai/docs/proxy/virtual_keys) for each
  user or team, and give users that key as the add-in's gateway token. Don't
  store it in an extension attribute, as
  [Keep credentials out of extension attributes](#keep-credentials-out-of-extension-attributes)
  describes.
  Virtual keys need a database connected to the proxy. Don't assign these
  keys to a proxy admin user, because a key owned by a proxy admin can call
  LiteLLM's admin endpoints.
* **Other paths**: LiteLLM's
  [pass-through routes](https://docs.litellm.ai/docs/pass_through/anthropic_completion)
  can forward any provider path with the gateway's provider credential, and
  they need no entry in `config.yaml`. Give the gateway a provider
  credential that you use only for this gateway, as
  [Required endpoints](#required-endpoints) describes.

### Route to Anthropic directly

Use this `config.yaml` to point the gateway at the Anthropic API.

```yaml theme={null}
model_list:
  - model_name: claude-opus-4-7
    litellm_params:
      model: anthropic/claude-opus-4-7
      api_key: os.environ/ANTHROPIC_API_KEY

litellm_settings:
  drop_params: true

general_settings:
  master_key: os.environ/LITELLM_MASTER_KEY
```

### Route to Amazon Bedrock

Use this `config.yaml` to route requests through Amazon Bedrock.

```yaml theme={null}
model_list:
  - model_name: claude-opus-4-7
    litellm_params:
      model: bedrock/us.anthropic.claude-opus-4-7
      aws_region_name: us-east-1

litellm_settings:
  drop_params: true

general_settings:
  master_key: os.environ/LITELLM_MASTER_KEY
```

### Route to Google Cloud Vertex AI

Use this `config.yaml` to route requests through Vertex AI.

```yaml theme={null}
model_list:
  - model_name: claude-opus-4-7
    litellm_params:
      model: vertex_ai/claude-opus-4-7
      vertex_project: your-gcp-project-id
      vertex_location: us-east5

litellm_settings:
  drop_params: true

general_settings:
  master_key: os.environ/LITELLM_MASTER_KEY
```

### Route to Azure

Use this `config.yaml` to route requests through Microsoft Foundry.

```yaml theme={null}
model_list:
  - model_name: claude-opus-4-7
    litellm_params:
      model: azure_ai/claude-opus-4-7
      api_base: https://your-resource.services.ai.azure.com/anthropic
      api_key: os.environ/AZURE_API_KEY
      extra_headers:
        x-api-key: os.environ/AZURE_API_KEY

litellm_settings:
  drop_params: true

general_settings:
  master_key: os.environ/LITELLM_MASTER_KEY
```

For detailed setup instructions, see
[LiteLLM's Anthropic format documentation](https://docs.litellm.ai/).

## What Anthropic collects

Even when inference goes through your own infrastructure, the add-in
communicates with `pivot.claude.ai` to load its interface and with
`claude.ai/api/` to evaluate feature flags. These connections transmit
operational telemetry such as which features are used, performance
timings, and error rates, so Anthropic can maintain and improve the
add-in experience. They do not transmit your prompts or Claude's
responses. For members of an organization that manages the add-in from
the Enterprise Admin Console, they also carry account details, as
[What leaves the device](/docs/office-agents/data-storage#what-leaves-the-device)
describes.

When the add-in uses Amazon Bedrock or Google Cloud Vertex AI, directly
or through a gateway, Anthropic collects information in accordance with
that platform's terms, consistent with Anthropic's arrangements with
customers. Anthropic does not have access to a customer's AWS or Google
instance, including prompts or outputs it contains. Anthropic does not
train generative models with such content or use it for other purposes.
Anthropic can access metadata such as tool use and token counts, and
uses such metadata for analytic and product-improvement purposes.

When the add-in uses Microsoft Foundry, directly or through a gateway,
Anthropic operates the Claude models as an independent processor for
Microsoft, and Anthropic's data use terms apply. For deployments hosted
on Azure, Anthropic processes prompts and completions on Azure
infrastructure and stores retained content there. Retained content
includes content flagged by Anthropic's safety systems for Anthropic to
review. Operational data that contains no prompts or completions is
stored on Anthropic's systems outside Azure. Examples include safety
classifier scores, identifiers, and usage and billing data. For
deployments hosted on Anthropic, prompts and responses are
processed on Anthropic's infrastructure. See
[Claude in Microsoft Foundry](https://platform.claude.com/docs/en/build-with-claude/claude-in-microsoft-foundry)
for details.

For details on what your organization's gateway or cloud provider logs,
contact your IT team.

To route an audit trail, including prompts, tool inputs, tool
outputs, and document references, to your own infrastructure, see
[Configure a custom OpenTelemetry collector](/docs/office-agents/opentelemetry).
That page covers the `otlp_endpoint`, `otlp_headers`,
`otlp_resource_attributes`, and `otlp_attr_max_chars` configuration keys,
the CORS requirements for the collector endpoint, and the full span
reference.

## Why sign-in redirects through pivot.claude.ai

During Google sign-in for Vertex AI, MCP connector authorization, or
Microsoft admin consent, your identity provider redirects the browser to a
page on `pivot.claude.ai`. Security reviewers sometimes ask whether this
means access tokens for your cloud provider, connector, or mailbox pass
through Anthropic's servers. They do not. This section explains what the
redirect carries in each flow and why the page cannot obtain a token.
[Claude account sign-in](#claude-account-sign-in-uses-no-redirect) involves
no redirect.

### OAuth authorization-code redirects

Google sign-in for Vertex AI uses the OAuth 2.0 authorization-code grant
and redirects to `pivot.claude.ai/auth/callback`. MCP connector
authorization uses the same grant with a dedicated
`pivot.claude.ai/auth/gateway-callback` redirect. In each case the URL
contains two query parameters:

* `code`: a one-time authorization code, not an access token
* `state`: a random value the add-in generated before sign-in started

The callback page is a static page served from `pivot.claude.ai`. It reads
those two parameters from the URL, shows a Copy button, and instructs you
to paste the value back into the add-in inside Office. The page has no
server-side logic that stores, forwards, or exchanges the code.

An authorization code on its own cannot be redeemed for an access token.
The token endpoint requires an additional secret that only the add-in
running on your machine holds:

* **MCP connector authorization**: a Proof Key for Code Exchange (PKCE)
  verifier. The add-in generates a random verifier locally, sends only its
  SHA-256 hash to the identity provider when sign-in starts, and keeps the
  verifier in browser session storage. The token endpoint rejects any
  exchange that does not present the original verifier.
* **Google sign-in for Vertex AI**: the `client_secret` belonging to the
  Google OAuth client your organization created during setup. This value
  is provisioned into the add-in's configuration on each user's machine
  and is sent only to `oauth2.googleapis.com` during token exchange.
  Anthropic does not have this value.

The add-in also verifies that the `state` value pasted back matches the
one it generated and stored locally before sign-in. A mismatch is
rejected. This prevents an attacker from tricking a user into completing
a sign-in the attacker initiated.

After the add-in exchanges the code, the resulting access and refresh
tokens are held in browser storage inside the Office add-in sandbox. The
add-in presents the access token only to the inference endpoint or MCP
server it was issued for, and presents the refresh token only to the OAuth
token endpoint. Each of these endpoints appears in the
[Network allowlist](#network-allowlist). These tokens never reach
`pivot.claude.ai`.

### Why the redirect cannot target localhost

Office add-ins run inside a sandboxed browser frame hosted by Microsoft
365\. There is no local web server to receive a loopback redirect, and the
browser tab that handles sign-in is isolated from the add-in frame's
storage. The redirect must therefore target a registered HTTPS URL, and
the callback page at `pivot.claude.ai` bridges the two contexts by
displaying the code for you to paste back into the add-in.

### Claude account sign-in uses no redirect

Signing in with a Claude account uses the OAuth 2.0 device authorization
grant, RFC 8628, instead of a redirect. The add-in requests a one-time
sign-in code from `claude.ai`, shows it in the task pane, and sends you to
`claude.ai` in your browser. It waits while you approve the sign-in there,
then obtains the access and refresh tokens directly from the `claude.ai`
token endpoint. During sign-in, no authorization code or token passes
through `pivot.claude.ai`, and there is nothing to paste back into the
add-in.

### Microsoft admin-consent redirects

The Microsoft Graph consent link in
[Grant Microsoft Graph consent](/docs/office-agents/outlook#grant-microsoft-graph-consent)
uses Microsoft's
[admin-consent endpoint](https://learn.microsoft.com/en-us/entra/identity-platform/v2-admin-consent).
By Microsoft's specification, the redirect back to
`pivot.claude.ai/auth/callback` carries only the consent outcome: an
`admin_consent` boolean and the `tenant` ID. It never carries an access
token or an authorization code. The callback page displays a confirmation
message and nothing else.

The Microsoft Graph access token itself is obtained separately through
[Nested App Authentication](https://learn.microsoft.com/en-us/office/dev/add-ins/develop/enable-nested-app-authentication-in-your-add-in),
where the Office host brokers the token directly into the add-in on the
user's machine. The Microsoft Authentication Library (MSAL) caches it in
the browser's local storage, and the add-in calls `graph.microsoft.com`
directly. While a member is signed in to Claude for Outlook with an
organization that
[manages the add-in from the Enterprise Admin Console](/docs/office-agents/admin-console),
MSAL keeps new copies of this token only in memory. The Graph token never
reaches `pivot.claude.ai` or any other Anthropic endpoint.

### Identify Anthropic's Microsoft Entra application

The admin consent link and Nested App Authentication both use a single
multi-tenant application that Anthropic publishes in Microsoft Entra ID.
When you review the consent prompt or the resulting enterprise
application in your tenant, confirm it matches these values.

| Field | Value |
| - | - |
| Display name | Claude for Office |
| Application (client) ID | `c2995f31-11e7-4882-b7a7-ef9def0a0266` |
| Publisher | Anthropic, PBC (verified publisher) |
| Supported account types | Accounts in any organizational directory |

The add-in uses the following redirect URIs with this application. Each
one exists for a specific Microsoft sign-in path, and none of them
receives a Microsoft access token in the URL.

| Redirect URI | Platform | Purpose |
| - | - | - |
| `https://pivot.claude.ai/auth/callback` | Web | admin consent confirmation page, receives only `admin_consent` and `tenant` from Microsoft. Google sign-in for Vertex AI reuses this URI for its [OAuth authorization-code redirect](#oauth-authorization-code-redirects) |
| `https://pivot.claude.ai/msal-redirect.html` | Single-page application | MSAL response bridge for Office on the web, where the host cannot broker tokens natively |
| `brk-multihub://pivot.claude.ai` | Single-page application | Nested App Authentication broker on Office desktop and Mac |

### Verify this in your own environment

You can confirm every claim above with a network capture on a test
machine:

* The redirect to `pivot.claude.ai/auth/callback` carries `code` and
  `state`, or `admin_consent` and `tenant`, in the query string. For an
  MCP connector the redirect to `pivot.claude.ai/auth/gateway-callback`
  carries `code` and `state`. No `access_token` parameter appears.
* The `POST` that exchanges the code goes to `oauth2.googleapis.com` for
  Vertex AI or to the connector's authorization server for an MCP
  connector, originates from the add-in frame, and includes the
  `client_secret` or `code_verifier` that never appeared in any request to
  `pivot.claude.ai`.
* A Claude account sign-in produces requests from the add-in frame to
  `claude.ai/v1/oauth/device_authorization` and `claude.ai/v1/oauth/token`,
  and no request to `pivot.claude.ai/auth/callback`.
* Microsoft Graph calls go directly to `graph.microsoft.com` with a
  bearer token that was issued by `login.microsoftonline.com` and never
  transited an Anthropic domain.

## Differences from signing in with a Claude account

When you sign in with a Claude account, the add-ins connect directly to
Anthropic, unless you sign in to an organization that manages them from
the Enterprise Admin Console. When you connect through a third-party
platform, the add-ins send inference requests to your organization's
infrastructure instead, and your IT team controls how that traffic is
routed and logged.

Some features work differently through third-party platforms, and
others aren't available. The third-party platform column also applies
to members of an organization that
[manages the add-in from the Enterprise Admin Console](/docs/office-agents/admin-console).

| Feature | Claude account | Third-party platform |
| - | - | - |
| Chat with your spreadsheet, deck, document, or email | Yes | Yes |
| Read and edit cells, slides, formulas, and document text | Yes | Yes |
| Read, search, and triage your mailbox and calendar (Outlook) | Yes | Yes |
| Connectors (S\&P, FactSet, and others) | Yes | Yes: remote MCP servers your admin configures. There's no connector directory, and users can't add their own. |
| Working across apps | Yes | No |
| Dictation | Yes | No |
| Icon search in PowerPoint | Yes | No. Claude builds icons from shapes instead. |
| Skills | Yes | Yes: built-in skills, skills your admin provides, and skills users upload. |
| File uploads | Yes | Yes, but uploaded files aren't available to code execution. |
| Web search | Yes | Vertex AI direct, Foundry direct, and gateways the add-in detects as routing to Vertex AI, Foundry, or the Anthropic API, where the provider allows it. The add-in checks when it connects and when you change models. Not available on Bedrock. |
| Code execution | Yes | Foundry direct, and gateways the add-in detects as routing to Foundry or the Anthropic API, where the provider allows it, checked the same way. On Foundry, code execution needs a deployment hosted on Anthropic and isn't available on deployments hosted on Azure. Not available on Bedrock or Vertex AI. |

On a gateway using `gateway_api_format: anthropic`, the add-in tells
where requests go from the `id` in the gateway's response, so the gateway
must pass the provider's response ID through unchanged.

If your team needs a feature that isn't available on your path, talk to
your Claude admin about which sign-in path fits your organization.

## Troubleshooting

### "Connection refused" or network error

The gateway URL or cloud endpoint is unreachable from the user's
network. Verify the URL is correct, the service is running, and there
are no firewall or VPN restrictions blocking the connection. Check the
[Network allowlist](#network-allowlist) to confirm all required domains
are allowed.

### 400 or "Something went wrong with your request"

The gateway or cloud provider rejected the request. Select Copy error
details, or the copy icon, next to the error: the text under `Raw error`
shows the gateway's or provider's own message. Your gateway or provider logs
have more.

In Outlook, if the model menu is missing or that message doesn't explain the
error, see
[Outlook messages fail or the model menu is missing](#outlook-messages-fail-or-the-model-menu-is-missing).

### 401 Unauthorized, "Authentication failed", or "Invalid authentication token"

The auth token is invalid or expired. For gateway connections, confirm
the token with your IT team. For direct-cloud connections, verify each of
these:

* the user's Entra ID account is in the assigned group
* the account is assigned to the
  [enterprise application](#limit-who-can-assume-the-bedrock-role), if that
  requires assignment
* the OIDC trust or OAuth client is configured correctly

For Foundry with an API key,
regenerate the key in Azure Portal, Keys and Endpoint. For keyless
Foundry sign-in, confirm the Entra app has the Azure Cognitive Services
`user_impersonation` permission with admin consent and that
`entra_scope` is `https://cognitiveservices.azure.com/.default`.

The error in the chat pane depends on your connection:

* **LLM gateway**: "Your organization's gateway didn't allow this request (HTTP 401)."
* **Foundry**: "Your organization's Foundry setup didn't allow this request (HTTP 401)."
* **Vertex AI with `gcp_base_url`**: "Your organization's Vertex gateway didn't allow this request (HTTP 401)."
* **other connections**: "Authentication failed. Please sign out and sign back in."

On the first three, the error then says to try again and to contact the
administrator. Where a new sign-in can bring a new token or key, such as with
Microsoft Entra ID or Google sign-in, it also suggests signing out and back
in. In Outlook, the sentence about which models Outlook needs can take the
place of the try-again sentence.

To see the gateway's or provider's own message, select Copy error details,
or the copy icon, next to the error, and read the text under `Raw error`.

Logging out deletes saved Outlook conversations, and it doesn't fix a 401
while the connection details and the sign-in stay the same. Work through the
checks at the start of this section first, even if the error says to sign
out. Logging out and signing in again helps in cases such as these:

* **new connection details**: your IT team issued a new token, key, or URL that a bootstrap endpoint can't apply for you.
* **Google sign-in with `gcp_base_url`**: the gateway's policy allows the user, and the error continues. A new sign-in gets a new Google token.
* **Microsoft Entra ID sign-in**: the checks find nothing wrong, and the error continues. The add-in renews this sign-in silently, and it might no longer be able to. After logging out, select Authorize access if it appears, then select Continue on the form for your connection type.

See
[Change or update your gateway connection](#change-or-update-your-gateway-connection).

In Outlook, if the model menu is missing or these checks don't explain the
error, see
[Outlook messages fail or the model menu is missing](#outlook-messages-fail-or-the-model-menu-is-missing).

### 403 Forbidden or "Access denied"

The token is valid but lacks the right permissions. For Bedrock, verify
the IAM role has `bedrock:InvokeModel` permissions. For Vertex, verify
your Google account has the Vertex AI User role on the project. For
gateways, check the token's scope with your IT admin, including which
models it may call. For Foundry, check
the resource's networking rules, or confirm the key belongs to the right
resource. For keyless Foundry sign-in, confirm the user holds the
Cognitive Services User role on the resource.

In Outlook, if the model menu is missing or these checks don't explain the
error, see
[Outlook messages fail or the model menu is missing](#outlook-messages-fail-or-the-model-menu-is-missing).

### 404 Not found

The add-in could not reach the expected API path. For gateways, verify
the URL is the base URL such as `https://litellm.example.com:4000`.
Don't include `/v1/messages` in the URL field. With
`gateway_api_format: anthropic`, the gateway must also answer
`GET /v1/models`. If that call fails, sign-in stops with an error.

In Outlook, if the error says that a model isn't available, the model menu
is missing, or these checks don't explain the error, see
[Outlook messages fail or the model menu is missing](#outlook-messages-fail-or-the-model-menu-is-missing).

### 500 or other server errors

The gateway or cloud provider encountered an internal error. Check your
gateway logs, such as `docker logs litellm` for LiteLLM, for
upstream provider errors. Try the request again, and contact your IT
admin if the issue persists.

### "This model requires a data retention setting"

The provider refused the selected model because of your account's data
retention setting. Amazon Bedrock calls this setting the data retention
mode, and Vertex AI calls it data sharing. Choose another model in the
model menu, or change the setting with your provider.

### "Enter model name" screen or "No Claude model" error

The add-in could not find Claude models when it connected. On a gateway,
sign-in usually stops at an "Enter model name" screen. On Bedrock, Vertex
AI, or Foundry direct, the connection error usually starts with "No Claude
model" or "Model unavailable". Check the cause for your connection path.

* **Gateway with `gateway_api_format: anthropic`**: the gateway's
  `GET /v1/models` response lists no Claude models, or test requests to the
  models that it lists failed. The screen says that it could not retrieve
  the model list in both cases. If the list has no Claude models, your IT
  team can correct it or give you a model ID to enter. If it has Claude
  models, your IT team needs to correct the list or allow your token to call
  those models. Entering an ID yourself usually doesn't help then, because
  the add-in replaces an ID that isn't on the list.
* **Gateway with `gateway_api_format: bedrock` or `vertex`**: none of the
  built-in models responded to the add-in's test requests. Confirm with your
  IT team that the gateway routes to a region or project with Claude models
  enabled.
* **Bedrock or Vertex AI direct**: confirm that at least one Claude model,
  Claude Sonnet 4.5 or later, is enabled in your account and region.
* **Foundry direct**: confirm that at least one Claude model is deployed in
  the resource Model catalog under its default deployment name, such as
  `claude-opus-4-8`.

Connecting doesn't show that Outlook will work: a model that Outlook doesn't
support, such as Claude Sonnet 4.6, is enough to connect. If you use Outlook
and enter a model ID, enter the ID of a model that Outlook supports and your
gateway serves. The example that Outlook shows on the "Enter model name"
screen is a supported model.

If the add-in connects and Outlook has no model menu or its messages fail, see
[Outlook messages fail or the model menu is missing](#outlook-messages-fail-or-the-model-menu-is-missing).

### Outlook messages fail or the model menu is missing

In Outlook, messages fail, the model menu at the bottom of the chat pane
doesn't appear, or both.

Outlook supports fewer models than Excel, PowerPoint, and Word. It needs a
Claude Opus model at version 4.7 or later, or a Claude Sonnet model at
version 5 or later. A newer model in another family doesn't meet this
requirement. A connection that works in the other apps can therefore fail in
Outlook.

To see what failed, select Copy error details, or the copy icon, next to the
error, and paste the result into a text editor. The `status` line shows the
HTTP status, the `model` line shows the model ID that Outlook sent, and the
text under `Raw error` shows what your gateway or cloud provider said. If
you don't manage the connection, send this text and a link to this section
to your IT team.

On Foundry direct, and on an LLM gateway that uses the default
`gateway_api_format: anthropic`, Outlook shows no model menu when the
connection offers no model under an ID that Outlook accepts. A supported
model isn't enough if its ID is a gateway alias that doesn't include its
Anthropic model ID, or a Foundry deployment name other than the default.
With no accepted ID to offer, Outlook usually sends each message to
`claude-opus-4-7`. If your gateway or Foundry resource serves Claude Opus 4.7
under that ID, messages work without the menu. If it refuses that ID, the
error in the chat pane depends on the HTTP status it returns.

| Status | Error in the chat pane |
| - | - |
| 400 | Starts with "Something went wrong with your request." |
| 401 | Starts with "Your organization's gateway didn't allow this request (HTTP 401)." or "Your organization's Foundry setup didn't allow this request (HTTP 401)." Some gateways return this status when a key or team isn't allowed to call the model. Logging out doesn't help then, and it deletes saved Outlook conversations. |
| 403 | Starts with "Access denied." On a gateway, the gateway's own message can follow. |
| 404 | Names the model and says that it "isn't available in your organization's Claude setup. Ask your administrator to enable it." |

Other statuses, and some gateway messages, show other errors.

Outlook can add this sentence to the 400, 401, and 403 errors in the table:
"If this keeps happening, tell your administrator that Claude for Outlook
needs Opus 4.7 or later, or Sonnet 5 or later." All four errors in the table
can also have a Learn more link, which opens
[Model availability](/docs/office-agents/outlook#model-availability).

The sentence or the link means that Outlook has a list of model IDs for the
connection and accepts none of them. The list holds the Claude models that
your gateway lists or the ID entered on the "Enter model name" screen. On
Foundry direct, it holds the deployments that have a default name. This can
happen even if you serve a supported model, because Outlook reads the model
family and version from the ID. An error without the sentence or the link can
have the same cause.

If your gateway or Foundry resource doesn't serve the ID on the `model` line,
or doesn't allow the user's token to call it, follow the steps for your
connection path. They can also bring back the model menu when messages work
without it.

On Foundry direct and on gateways that use the `anthropic` format, the menu
can also appear while the selected model fails. The errors then start the
same way, without the added sentence or the Learn more link. If the menu
holds more than one model, the 404 error ends with "or choose another in the
model menu." Choose another model in the menu.

On Foundry direct, the menu shows what the add-in found when the user signed
in, so a deployment removed since then stays in it until the user signs in
again.

#### Fix a gateway that uses the `anthropic` format

These steps are for your IT team.

**1. Choose a model ID that Outlook accepts**

Serve Claude Opus 4.7 as `claude-opus-4-7`, as in the
[LiteLLM examples](#example-gateway-configuration-with-litellm), or
another supported model under its Anthropic model ID, such as
`claude-opus-5`. If your gateway uses its own alias, the alias must
include the whole Anthropic model ID of the supported model that it routes
to, such as `prod-claude-opus-4-8` or `claude-sonnet-5-eu`. Outlook reads
the model family and version from the ID, so keep both in the alias and
write the version with hyphens.

**2. Serve and list the model**

Add the model to the gateway under that ID, and list the ID in the
response to `GET /v1/models` for your users' tokens. Outlook doesn't add a
model ID to its model menu when the ID appears only in the
`available_models` key in your manifest or bootstrap response.

If `GET /v1/models` fails, fix that first, because sign-in stops with an
error. If it succeeds but can't include any Claude models, serve Claude
Opus 4.7 as `claude-opus-4-7` if you can. For a user who is already signed
in, Outlook then usually sends messages to that ID, and they work without
the model menu and without a log-out. A user who signs in later has to
enter that ID on the "Enter model name" screen, so give it to them.

If you can't serve that ID, serve another supported model under its exact
Anthropic model ID and give that ID to users who sign in later. For users
who are already signed in, follow the steps after "Reopen the Claude pane".

**3. Allow your users' tokens to call the model**

If the gateway limits each key or team to a list of models, add the
model ID to that list.

**4. Reopen the Claude pane**

Check that `GET /v1/models` answers a user's token successfully within
5 seconds, because the model menu needs that answer. Then ask each Outlook
user to close the Claude pane, select an email, and select the
[Claude button](/docs/office-agents/outlook#install-for-yourself) again. The
add-in reads the gateway's model list each time the pane loads, so a
change to that list doesn't need a log-out. If the gateway now lists the
model and the menu still doesn't appear, ask the user to restart Outlook,
or to reload the page in Outlook on the web.

If `GET /v1/models` can't include any Claude models and you can't serve the ID
on the `model` line of a user's failed message, that user has to enter a model
ID, which takes a new sign-in. Use these steps only in that case.

**1. Confirm the model ID**

Confirm that the gateway serves a model that Outlook supports under that
model's exact Anthropic model ID, such as Claude Opus 5 as
`claude-opus-5`. The add-in doesn't test that ID at sign-in, so a wrong ID
shows up only when a message fails.

**2. Tell the user what logging out deletes**

Tell the user that logging out deletes their saved Outlook conversations,
their writing style, and what Claude has learned about their writing, as
described in
[Change or update your gateway connection](#change-or-update-your-gateway-connection).

**3. Ask the user to log out and sign in again**

Ask them to log out, sign in again, and enter that ID on the "Enter model
name" screen.

#### Fix a Foundry direct connection

These steps are for your IT team.

**1. Deploy a supported model under its default name**

In Microsoft Foundry, deploy a supported model and keep its default
deployment name, which is one of the following:

* `claude-opus-4-7`
* `claude-opus-4-8`
* `claude-opus-5`
* `claude-opus-5-5`
* `claude-sonnet-5`
* `claude-sonnet-5-5`

See
[Claude in Microsoft Foundry](https://platform.claude.com/docs/en/build-with-claude/claude-in-microsoft-foundry)
for where each model is hosted. Outlook ignores a deployment with any
other name, even if the `available_models` key in your manifest or
bootstrap response lists it. A deployment's name can't be changed, so if
yours has a custom name, create a new deployment.

**2. Sign in again**

The add-in checks which models are deployed only when it connects. Ask
each Outlook user to send a message first, choosing another model if the
menu is there. If it works and they don't need the menu, they can skip
this step. Anyone else needs a new sign-in. Logging out deletes their
saved Outlook conversations, their writing style, and what Claude has
learned about their writing, so tell them that first. Then ask them to log
out and sign in again, as described in
[Change or update your gateway connection](#change-or-update-your-gateway-connection).

#### Fix Bedrock, Vertex AI, and gateways in those formats

On Bedrock direct, Vertex AI direct, and gateways that use
`gateway_api_format: bedrock` or `vertex`, the add-in uses a built-in model
list, so Outlook shows the model menu. If the selected model fails, choose
another in the menu. If every model fails, confirm that at least one of the
models in the menu is enabled in the account or project that serves your
requests and, on a gateway, that the gateway routes that model's ID. Then
choose that model in the menu.

### A connector shows "Connection failed" or can't sign in

The add-in couldn't use the MCP server from the user's machine. To read the
error, select the + button at the bottom of the chat pane, select
Connectors, and read the error under a connector marked "Connection failed".

* **The error says "Failed to fetch", "Load failed", or "timed out"**: the
  browser gave the add-in no response. Check for each of these causes:
  * **Blocked host**: confirm that the server's host, and its authorization
    server's host, are on your [Network allowlist](#network-allowlist).
  * **Missing CORS headers**: check the
    [CORS requirements for connectors](#cors-requirements-for-connectors).
  * **`http` address**: the add-in's page uses `https`, so the browser
    blocks its requests to an address such as
    `http://tools.example.com/mcp`. Serve the MCP endpoint over `https`, and
    list the `https` address.
  * **Slow server**: "timed out" can also mean that the server took more
    than 15 seconds to answer.
* **The server works in Claude Desktop or Claude Code**: those apps don't
  enforce CORS. Check the
  [CORS requirements for connectors](#cors-requirements-for-connectors).
* **The error says the server "refused the credentials it was sent (HTTP
  401\)"**: the add-in tried to connect without a user sign-in, and the
  server answered `401`.
  * **A server in `mcp_servers`**: check that the names and values in the
    entry's `headers` are still valid on the server. If the entry has no
    `headers`, add the credential that the server expects in `headers`. If
    users should sign in to the server with OAuth, set `"discover": true` on
    its entry.
  * **A server from the Enterprise Admin Console**: check that the entries
    under "Headers" are still valid on the server. If the server needs a
    credential, set "OAuth" to "Auto-register (dynamic client registration)"
    so that members sign in, as in
    [Check which MCP servers the add-in uses](/docs/office-agents/admin-console#check-which-mcp-servers-the-add-in-uses).
    The server must then meet the
    [OAuth sign-in requirements](#oauth-sign-in-requirements).
* **The server needs no authentication but shows "Connect"**: the add-in
  offers a sign-in that the server can't complete. Once you change the
  setting, an add-in that is already running can keep showing "Connect" until
  it reloads.
  * **A server in `mcp_servers`**: set `"discover": false` on its entry. See
    [Choose whether users sign in](#choose-whether-users-sign-in).
  * **A server from the Enterprise Admin Console**: add at least one entry
    under "Headers", such as `X-Tenant-ID`, and set "OAuth" to "None". The
    server must allow that header. See
    [CORS requirements for connectors](#cors-requirements-for-connectors).
* **"Connect" ends in an error**: the error appears on the card that
  "Connect" opens, not in the list. Compare the server with the
  [OAuth sign-in requirements](#oauth-sign-in-requirements), and its
  authorization server with the
  [CORS requirements for connectors](#cors-requirements-for-connectors).
* **A server from the Enterprise Admin Console is missing from the menu**:
  check whether the add-in can use it. See
  [Check which MCP servers the add-in uses](/docs/office-agents/admin-console#check-which-mcp-servers-the-add-in-uses).
* **The connector is Microsoft 365**: see
  [Microsoft 365 connector](#microsoft-365-connector).

### Streaming responses fail or hang

Verify that your gateway supports Server-Sent Events (SSE) pass-through.
Some proxy configurations strip or buffer SSE connections, which
prevents streaming responses from reaching the add-in.

### A feature I expected is not available

Dictation, working across apps, and icon search in PowerPoint aren't
available through third-party platforms, and connectors are limited to the
MCP servers your admin configures. If you need these, ask your admin about signing in with a
Claude account instead. Web search and code execution depend on where
your gateway or cloud provider sends requests; see
[Differences from signing in with a Claude account](#differences-from-signing-in-with-a-claude-account).