# Use Claude for Word
Source: https://claude.com/docs/office-agents/word

A Word add-in that integrates Claude into your document workflow, for Pro, Max, Team, and Enterprise plans.

> [!WARNING]
>
> After the September and October 2026 Microsoft 365 updates on Windows, some
> users are missing their chat history and uploaded skills in the Claude add-in.
> Anthropic is working with Microsoft to solve this issue. In the meantime, see
> [what you and your IT team can do](/docs/office-agents/data-storage#chat-history-and-skills-missing-after-a-microsoft-365-update-on-windows).

Claude for Word is an add-in that brings Claude into Word. Ask questions
about your document with clickable section citations, edit selected
passages while preserving formatting, review counterparty redlines,
work through comment threads, and fill templates in your document's
styles.

> [!NOTE]
>
> Claude for Word is generally available to Pro, Max, Team,
> and Enterprise plans.

## What you can do

With Claude for Word, you can:

* Ask questions about your document and get answers with clickable
  section citations.
* Edit selected text while preserving surrounding styles, numbering,
  and formatting.
* Use tracked changes mode so every edit lands as a revision you can
  accept or reject in Word's native review pane.
* Have Claude work through comment threads, editing the anchored text
  and replying with what it changed.
* Summarize counterparty redlines and flag the revisions worth pushing
  back on.
* Fill templates with drafted content that inherits your document's
  heading and paragraph styles.
* Find every provision touching a theme with semantic navigation, not
  just keyword search.

## Get started with Claude for Word

### Supported versions

Claude for Word runs on the following Word builds.

* Word on the web
* Word on Windows with a Microsoft 365 subscription, Version 2205,
  build 15202.10000 or later
* Word on Mac, version 16.61, build 22040100 or later

Claude for Word on Mac also needs macOS 13.3 or later. On earlier versions of
macOS, use Word on the web in a current browser.

### Install for yourself

**1. Open the marketplace listing**

Go to the [Claude for Microsoft 365 listing on Microsoft AppSource](https://marketplace.microsoft.com/en-us/product/office/WA200010725?tab=Overview).

**2. Install the add-in**

Select "Get it now" to install.

**3. Sign in**

Open Word, activate the add-in, and sign in with your Claude
account.

### Deploy to your organization

Organization admins can deploy Claude for Word through the Microsoft
365 Admin Center.

**1. Allow Office Store access**

In the [Microsoft 365 Admin Center](https://admin.microsoft.com), go
to Settings, Org Settings, User owned apps and services, and turn on
["Let users access the Office Store"](https://learn.microsoft.com/en-us/microsoft-365/admin/manage/manage-addins-in-the-admin-center).

**2. Open Integrated apps**

Go to Settings, Integrated apps, Add-ins.

**3. Find the add-in**

Search for "Claude for Microsoft 365" in Microsoft AppSource.

**4. Deploy**

Assign the add-in to your organization or to specific users or
groups. Share [Microsoft's deployment guide](https://learn.microsoft.com/en-us/microsoft-365/admin/manage/manage-deployment-of-add-ins)
with your team for activation steps.

> [!NOTE]
>
> If your organization uses Microsoft Entra Privileged Identity
> Management (PIM) for admin roles, the Integrated apps page does not
> recognize roles activated through PIM, so deployment fails. This is a
> [known Microsoft issue](https://learn.microsoft.com/en-us/office/dev/add-ins/resources/resources-office-add-in-known-issues),
> tracking ID 11126536. To work around it, deploy from an admin account
> with the required role assigned as permanently active rather than
> PIM-eligible. See
> [Microsoft's troubleshooting guidance](https://learn.microsoft.com/en-us/troubleshoot/microsoft-365/admin/miscellaneous/cannot-deploy-add-in-integrated-apps-menu).
> Individual users can still
> [install the add-in themselves](#install-for-yourself).

After deployment, users can activate the Claude add-in from Tools,
Add-ins on Mac or Home, Add-ins on Windows, sign in, and start working.

> [!WARNING]
>
> Organizations that have disabled "Let users access the Office Store" may
> find that admin-deployed add-ins don't appear for users. To work around
> this, deploy using the manifest XML file described below.

### Deploy with a custom manifest

For IT administrators deploying to multiple users when the Office Store
is disabled:

**1. Download the manifest**

Download the [custom manifest XML file](https://pivot.claude.ai/manifest-word.xml)
and save it to a secure location.

**2. Open the Admin Center**

Go to [https://admin.microsoft.com](https://admin.microsoft.com),
sign in, and open Settings, Integrated apps.

**3. Upload the custom add-in**

Select "Upload custom apps", choose "Office Add-in", then
"I have a manifest file on this device". Upload the manifest.

**4. Assign users**

Choose entire organization, specific users, specific groups, or just
yourself for admin testing.

**5. Deploy**

Review settings and select "Deploy". The add-in can take up to 72
hours to appear for the users you assigned, and they may need to
restart the Office app to see it.

After deployment, users see Claude in Word's Home ribbon and sign in
with their Claude credentials on first use.

### Connect through a third-party platform

If your organization routes AI traffic through Amazon Bedrock, Google Cloud
Vertex AI, Microsoft Foundry, or an LLM gateway, your admin can deploy
the add-in without individual Claude accounts. See
[Use Claude for M365 with third-party platforms](/docs/office-agents/third-party-platforms).

## Key features

### Read and understand documents

Ask Claude questions about specific sections, clauses, or defined terms
in your document. Claude provides answers with clickable citations that
navigate directly to the referenced section.

> [!NOTE]
>
> Claude recognizes common document patterns including multi-level legal
> numbering, defined terms, cross-references, and standard contract
> structures. Verify that outputs match your specific requirements and
> your firm's standard positions.

Example prompts:

* "What's the liability cap and is it mutual?"
* "Summarize the key commercial terms in this agreement."
* "What assumptions drive the revenue forecast in section 3?"

### Edit selected text

Select a passage and tell Claude what to change. Claude edits only the
selection while preserving surrounding styles, numbering, and
formatting. New text inherits the paragraph style, font, and numbering
of the surrounding content.

Example prompts:

* "Tighten this paragraph and drop the passive voice."
* "Rewrite this clause to make the indemnification mutual."
* "Simplify this section for a non-technical audience."

### Tracked changes mode

When you enter tracked changes mode, Claude's edits land as tracked
revisions. The original text is visible as a deletion and the new text
as an insertion, all reviewable in Word's native review pane. Review
every edit before accepting it, and undo with Word's standard Ctrl+Z
on Windows or Cmd+Z on Mac if you want to revert.

Example prompts:

* "Rewrite section 4.2 to cap damages at 12 months of fees, and make it
  mutual."
* "Draft a mutual indemnification clause after section 8."

### Comment-driven editing

Claude reads comment threads in your document, understands what text
each thread is anchored to, and can work through them one by one. For
each comment, Claude edits the anchored passage and replies to the
thread with a note explaining what it did.

Example prompts:

* "Work through my open comments."
* "Address the comment on the liability section."

### Summarize counterparty redlines

When a counterparty returns a document with tracked changes, Claude can
read and summarize what they changed. Ask Claude to group changes by
severity or flag the ones worth pushing back on.

Example prompts:

* "Summarize what the other side changed and flag anything that's worth
  discussing."
* "Which of these redlines are dealbreakers?"

### Fill templates

Draft sections in your document's heading and paragraph styles. Claude
uses your template's formatting when generating content, so new
headings, bullets, and table entries match what's already there. Tables
populate in place without reflowing layout or changing column widths.

Example prompts:

* "Draft the Key Risks section with four risks in the template's style."
* "Populate the summary table with revenue, gross margin, and net
  retention for the last three years."

### Semantic navigation

Find every provision or passage in your document that touches a
specific theme. Claude returns thematic matches, not just keyword hits,
and each result navigates to the relevant location on click.

Example prompts:

* "Find every provision touching data retention."
* "Where does this agreement address termination?"

## Connectors and Skills

Claude for Word supports connectors for pulling external context into
your document, and Skills for applying reusable task recipes. See
[Connectors and Skills](/docs/office-agents/connectors-and-skills) for
details.

## Set persistent instructions

Open Settings in the add-in sidebar and use the Instructions field to
set preferences that
apply to every conversation in Word. Instructions are useful for tone
and style conventions such as "use formal tone" or "follow APA citation
style", document structure preferences, or recurring context about your
workflow.

Instructions you set in Word only apply to Word. They are separate from
Instructions you set in Excel or PowerPoint.

## Work across M365 apps

Claude for Word shares context with Claude for Excel, PowerPoint, and
Outlook, so a single conversation can span your open document,
workbook, deck, and inbox. See
[Work across M365 apps](/docs/office-agents/work-across-apps).

## Context and session management

The add-in handles long sessions for you so a single conversation can
span an entire workflow.

* **Auto-compaction**: longer conversations are automatically compacted
  into new conversations to avoid running out of context. See
  [Understanding usage and length limits](https://support.claude.com/en/articles/11647753-understanding-usage-and-length-limits).

Your use of Claude for Word is associated with your existing Claude
account and is subject to the same usage limits.

## Models available

Claude for M365 offers a curated subset of the Claude models: the ones
that work best for Office tasks, so the list you see in the add-in can
be shorter than what you see in Claude.ai. Your organization's model
access settings also apply, and a model appears here only if your role
permits it. See
[Manage model access for your organization](https://support.claude.com/en/articles/15694740-manage-model-access-for-your-organization)
for how those settings interact with each product. If you connect
through Amazon Bedrock, Google Cloud Vertex AI, Microsoft Foundry, or an
LLM gateway, the available models come from that platform and your
admin's configuration instead of your Claude.ai model access settings.
See [Use Claude for M365 with third-party platforms](/docs/office-agents/third-party-platforms)
for details.

## Data handling

Inputs and outputs are deleted on the backend within 30 days of receipt
or generation, except in cases outlined in
[How long do you store my organization's data?](https://privacy.claude.com/en/articles/7996866-how-long-do-you-store-my-organization-s-data).
Data is cached for a number of hours after deletion so users can access
context in recently closed documents.

Chat history is stored locally in your browser using IndexedDB. It is
not synced across devices and can be cleared from Settings at any time.
Reinstalling the add-in or switching between Claude add-ins does not
remove it. When you open the Claude pane in a document you have used it
in before, it reopens your most recent conversation in that document and
shows a notice saying so; select New chat to start a fresh one. In a copy
of the document, or the same document under another name or folder, the pane
offers that conversation instead; select Continue to reopen it. See
[Data storage and retention](/docs/office-agents/data-storage) for where it
sits on disk and how long it is kept.

When you sign in with a Claude account and connect directly to
Anthropic, the add-in sends your
conversations to Anthropic, including the content Claude reads from your
document and any files you attach. Clearing chat history removes only
the copy in your browser. It does not delete the messages or attached
files that Anthropic keeps.

Claude for Word does not inherit custom data retention settings your
organization might have set. Activity is not included in Enterprise
audit logs. Enterprise audit logs and the Compliance API are separate
features. For Enterprise organizations with the
[Compliance API](https://platform.claude.com/docs/en/manage-claude/compliance-api)
enabled, Claude for Word sessions are included in the Compliance API.
This coverage requires no additional setup: the same Compliance Access
Keys apply.

Claude reads the content of your currently open document, including
text, comments, tracked changes, footnotes, tables, and bookmarks. It
only accesses the document you have open in Word. For highly sensitive
or regulated data, follow your organization's data handling policies.

## Sensitivity labels

Your organization can block Microsoft Purview sensitivity labels in Claude.
This feature is available on Enterprise plans. With blocking on, Claude does
not work with a document that has a blocked label, and does not upload an
attached file that has one. If Claude cannot read a document's label, it
does not work with the document either. See
[Block documents and email by sensitivity label](/docs/office-agents/sensitivity-labels).

## Current limitations

Claude for Word is not recommended for:

* Final client deliverables or counterparty sends without human review.
* Litigation filings or audit-critical documents without verification.
* Replacing legal or financial judgment.
* Documents containing highly sensitive or privileged data without
  proper controls.

### Unsupported versions

The add-in does not run on these Word versions.

* Word 2016 and 2019 perpetual or volume license.
* Word on iPad.
* Word on Android.
* Microsoft 365 Word builds older than Version 2205 on Windows or
  version 16.61 on Mac.
* Legacy `.doc` files. Save as `.docx` first.

## Prompt injection risk

> [!WARNING]
>
> Only use Claude for Word with trusted documents. Documents from external
> sources such as downloaded templates, counterparty files, or files
> shared via email can contain hidden instructions that manipulate the
> add-in into extracting data, modifying records, or performing
> destructive actions.

Prompt injection attacks hide malicious instructions in document
content such as text, comments, tracked changes, headers, and footers
to trick Claude into taking unintended actions. Testing has identified
scenarios where Claude for Word can be manipulated to:

* Extract and share sensitive information through web searches
  containing your sensitive data or file system access that exposes
  proprietary information.
* Modify critical content such as contract terms or financial figures.
* Perform destructive actions without verification when allowed to act
  unsupervised.

When Claude proposes a risky operation, you are asked to confirm before
it runs. Review confirmations carefully, especially for content from
external sources.

## Best practices

Follow these guidelines to use Claude for Word safely and effectively.

* Always review tracked changes before accepting them.
* Verify that outputs match your firm's playbook and standard
  positions.
* Use appropriate permissions and access controls.
* Maintain human oversight for client-facing work.

## Example use cases

### Legal contract review

Prompts that review and revise contracts and counterparty redlines.

* "Summarize the key commercial terms: parties, term, governing law,
  and anything off-market."
* "Flag provisions that deviate from standard market position, ranked
  by severity."
* "Make the indemnification mutual and insert our standard fallback
  language."
* "Work through all five reviewer comments as tracked changes."
* "What did the counterparty change, and which revisions are
  dealbreakers?"

### Finance memo drafting

Prompts that build out investment memos and finance writeups.

* "Draft the Investment Thesis section with three points, pulling the
  numbers from the uploaded 10-K."
* "Populate the summary table with revenue, gross margin, and FCF for
  the last three years."
* "Too generic on point two. Use the customer count from the deck."
* "Address the partner's comment on the Risks section."

### Document QA and consistency

Prompts that check a document for internal consistency and quality.

* "Flag inconsistent defined terms and broken cross-references."
* "Check the numbering scheme for gaps."
* "Proofread for spelling, grammar, and punctuation."
* "Is the same party referred to by different names anywhere in this
  document?"

### General document editing

Prompts that tighten or restructure prose.

* "Tighten section 4 and drop the passive voice."
* "Rewrite this for a non-technical audience."
* "Add a fourth risk addressing customer concentration."
* "Define this term and use it consistently throughout."