# Work across M365 apps
Source: https://claude.com/docs/office-agents/work-across-apps

Let Claude read from one Microsoft 365 app and make changes in another in a single conversation.

> [!WARNING]
>
> After the September and October 2026 Microsoft 365 updates on Windows, some
> users are missing their chat history and uploaded skills in the Claude add-in.
> Anthropic is working with Microsoft to solve this issue. In the meantime, see
> [what you and your IT team can do](/docs/office-agents/data-storage#chat-history-and-skills-missing-after-a-microsoft-365-update-on-windows).

Claude can coordinate between the Excel, PowerPoint, Word, and Outlook
add-ins in your Microsoft 365 suite. Instead of switching between apps
and re-providing context each time, Claude can read from one app and
make changes in another.

> [!NOTE]
>
> Working across apps is available when you sign in with your Claude
> account directly. It is not supported when connecting through Amazon
> Bedrock, Google Cloud Vertex AI, Microsoft Foundry, or an LLM gateway.

## Requirements

Install each Claude for M365 add-in and confirm your plan before turning
on cross-app mode.

* A paid Claude plan: Pro, Max, Team, or Enterprise.
* [Claude for Excel](/docs/office-agents/excel) installed from the
  Microsoft AppSource.
* [Claude for PowerPoint](/docs/office-agents/powerpoint) installed
  from the Microsoft AppSource.
* [Claude for Word](/docs/office-agents/word) installed from the
  Microsoft AppSource.
* [Claude for Outlook](/docs/office-agents/outlook) installed from the
  Microsoft AppSource.

## Enable cross-app mode

**1. Install each add-in**

Install Claude for Excel, PowerPoint, Word, and Outlook from the
Microsoft AppSource. Open each app and activate the add-in at
least once before using cross-app features.

**2. Enable per add-in**

Open Settings in each add-in and turn on "Let Claude work across
files". Pro and Max plans have this on by default; Team and
Enterprise plans default to off. The toggle is per-device, so enable
it in every host you want to coordinate from.

Once enabled, connected-app indicators appear in the sidebar when other
Excel, PowerPoint, Word, or Outlook sessions are linked.

## How it works

When you describe a task that involves multiple files or apps, Claude
coordinates automatically:

* Claude uses the Excel, PowerPoint, Word, and Outlook add-ins to read
  from and write to open files and email threads.
* Context transfers between apps automatically, so you don't need to
  copy and paste information manually.

You stay in one place while Claude does the switching.

## What you can do

### Read and write across open apps

Claude can read data from an open Excel workbook, PowerPoint
presentation, Word document, or Outlook email thread, and make changes
to them directly. For example:

* Pull numbers from an Excel model into a PowerPoint slide or a Word
  memo.
* Update a chart in PowerPoint with the latest figures from Excel.
* Read content from a presentation and use it to populate a spreadsheet.
* Summarize a Word document into PowerPoint slides.
* Draft a Word memo using data from an Excel workbook.
* Open an attached letter of intent in Word with the Outlook thread
  already loaded as context.
* Pull figures from an email thread into an open Excel model.

### Pass context between apps

Claude carries relevant context forward when working across multiple
files. If you've been building a financial model in Excel and ask Claude
to create a summary deck or draft an investment memo, Claude already
understands the model's structure and key outputs, so you don't need to
re-explain.

## Skills work across apps

Skills you've enabled in your Claude settings apply when Claude is
working in Excel, PowerPoint, Word, or Outlook during a cross-app task. If you
have a Skill that enforces your team's modeling conventions in Excel and
another that matches your slide template in PowerPoint, Claude uses each
one in the right app as it moves through the workflow.

For more on Skills, see
[Use Skills in Claude](https://support.claude.com/en/articles/12512180-use-skills-in-claude).

## Manage access as an admin

Team and Enterprise organization owners can control whether team members
can access this capability.

**1. Open organization settings**

Go to Organization settings, Products, Office Agents.

**2. Toggle the setting**

Turn "Let Claude work across apps" on or off.

Admins can also manage member access to the Claude for Excel,
PowerPoint, Word, and Outlook add-ins through the Microsoft 365 Admin
Center.

## Data handling

Inputs and outputs are deleted from Anthropic's backend within 30 days
of receipt or generation, except in cases outlined in
[How long do you store my organization's data?](https://privacy.claude.com/en/articles/7996866-how-long-do-you-store-my-organization-s-data).

The Claude for M365 add-ins do not inherit custom data retention
settings your organization may have set, and activity is not included in
Enterprise audit logs or data exports. Enterprise audit logs and the
Compliance API are separate features. For Enterprise organizations with
the [Compliance API](https://platform.claude.com/docs/en/manage-claude/compliance-api)
enabled, add-in sessions are included in the Compliance API. This
coverage requires no additional setup: the same Compliance Access Keys
apply.

Chat history is stored locally in your browser and can be cleared from
Settings at any time. The add-ins also send your conversations to
Anthropic, including the content Claude reads from your open workbooks,
documents, presentations, email, and calendar, and any files you attach.
Clearing chat history removes only the copy in your browser. It does not
delete the messages or attached files that Anthropic keeps.

## Current limitations

* Claude can only read from and write to files that are currently open
  in Excel, PowerPoint, or Word, and the email or event currently open
  in Outlook.
* Claude cannot create, open, close, or switch files directly. The files
  and add-ins must be open with the feature turned on.

## Troubleshooting

### Claude doesn't see my open file

Make sure the add-in is activated in the app (Tools, Add-ins on Mac or
Home, Add-ins on Windows) and that working across apps is turned on in
the add-in settings.

### Changes aren't appearing in the other app

Claude works on open files in sequence. Wait for Claude to finish its
current action, then check the target file. You may need to ask Claude
to refresh or re-read the file.